## Contributing to documentation

The documentation for this SDK lives at [platform.claude.com/docs/en/api/sdks/go](https://platform.claude.com/docs/en/api/sdks/go). To suggest changes, open an issue.

## Setting up the environment

To set up the repository, run:

```sh
$ ./scripts/bootstrap
$ ./scripts/lint
```

This will install all the required dependencies and build the SDK.

You can also [install go 1.25+ manually](https://go.dev/doc/install).

## Modifying/Adding code

Most of the SDK is generated code. Modifications to code will be persisted between generations, but may
result in merge conflicts between manual patches and changes from the generator. The generator will never
modify the contents of the `lib/` and `examples/` directories.

## Adding and running examples

All files in the `examples/` directory are not modified by the generator and can be freely edited or added to.

```go
# add an example to examples/<your-example>/main.go

package main

func main() {
  // ...
}
```

```sh
$ go run ./examples/<your-example>
```

## Using the repository from source

To use a local version of this library from source in another project, edit the `go.mod` with a replace
directive. This can be done through the CLI with the following:

```sh
$ go mod edit -replace github.com/anthropics/anthropic-sdk-go/v2=/path/to/anthropic-sdk-go
```

## Running tests

Most tests require you to [set up a mock server](https://github.com/dgellow/steady) against the OpenAPI spec to run the tests.

```sh
$ ./scripts/mock
```

```sh
$ ./scripts/test
```

## Formatting

This library uses the standard gofmt code formatter:

```sh
$ ./scripts/format
```

## License

By contributing to this repository, you agree that your contributions are licensed under the Apache License, Version 2.0 (see [LICENSE](LICENSE)).
