# Migration guide

To upgrade to version 2 of the SDK, follow the [migration guide](https://platform.claude.com/docs/en/api/migration-2026-10-21#go) in the Claude API docs.
