# Anthropic SDK for Go

<!-- x-release-please-start-version -->

<a href="https://pkg.go.dev/github.com/anthropics/anthropic-sdk-go/v2"><img src="https://pkg.go.dev/badge/github.com/anthropics/anthropic-sdk-go/v2.svg" alt="Go Reference"></a>

<!-- x-release-please-end -->

The Anthropic SDK for Go provides access to the [Claude API](https://docs.anthropic.com/en/api/) from Go applications.

## Documentation

Full documentation is available at **[platform.claude.com/docs/en/api/sdks/go](https://platform.claude.com/docs/en/api/sdks/go)**.

## Installation

<!-- x-release-please-start-version -->

```go
import (
	"github.com/anthropics/anthropic-sdk-go/v2" // imported as anthropic
)
```

<!-- x-release-please-end -->

Or explicitly add the dependency:

<!-- x-release-please-start-version -->

```sh
go get -u 'github.com/anthropics/anthropic-sdk-go/v2@v2.27.0'
```

<!-- x-release-please-end -->

## Getting started

```go
package main

import (
	"context"
	"fmt"

	"github.com/anthropics/anthropic-sdk-go/v2"
	"github.com/anthropics/anthropic-sdk-go/v2/option"
)

func main() {
	client := anthropic.NewClient(
		option.WithAPIKey("my-anthropic-api-key"), // defaults to os.LookupEnv("ANTHROPIC_API_KEY")
	)
	message, err := client.Messages.New(context.TODO(), anthropic.MessageNewParams{
		MaxTokens: 1024,
		Messages: []anthropic.MessageParam{
			anthropic.NewUserMessage(anthropic.NewTextBlock("What is a quaternion?")),
		},
		Model: anthropic.ModelClaudeOpus5_6,
	})
	if err != nil {
		panic(err.Error())
	}
	fmt.Printf("%+v\n", message.Content)
}
```

## Requirements

Go 1.25+

## Contributing

See [CONTRIBUTING.md](./CONTRIBUTING.md).

## License

This project is licensed under the Apache License, Version 2.0. See the [LICENSE](LICENSE) file for details. Versions released before the change from the MIT License, and third-party contributions merged before it, remain under the MIT License. See [LICENSE-MIT](LICENSE-MIT).
