# Shared Params Types

- <a href="https://pkg.go.dev/github.com/anthropics/anthropic-sdk-go/v2/shared">shared</a>.<a href="https://pkg.go.dev/github.com/anthropics/anthropic-sdk-go/v2/shared#ErrorType">ErrorType</a>

# Shared Response Types

- <a href="https://pkg.go.dev/github.com/anthropics/anthropic-sdk-go/v2/shared">shared</a>.<a href="https://pkg.go.dev/github.com/anthropics/anthropic-sdk-go/v2/shared#APIErrorObject">APIErrorObject</a>
- <a href="https://pkg.go.dev/github.com/anthropics/anthropic-sdk-go/v2/shared">shared</a>.<a href="https://pkg.go.dev/github.com/anthropics/anthropic-sdk-go/v2/shared#AuthenticationErrorObject">AuthenticationErrorObject</a>
- <a href="https://pkg.go.dev/github.com/anthropics/anthropic-sdk-go/v2/shared">shared</a>.<a href="https://pkg.go.dev/github.com/anthropics/anthropic-sdk-go/v2/shared#BillingErrorObject">BillingErrorObject</a>
- <a href="https://pkg.go.dev/github.com/anthropics/anthropic-sdk-go/v2/shared">shared</a>.<a href="https://pkg.go.dev/github.com/anthropics/anthropic-sdk-go/v2/shared#ClaudeCodeKeyCreatorNotMemberErrorDetails">ClaudeCodeKeyCreatorNotMemberErrorDetails</a>
- <a href="https://pkg.go.dev/github.com/anthropics/anthropic-sdk-go/v2/shared">shared</a>.<a href="https://pkg.go.dev/github.com/anthropics/anthropic-sdk-go/v2/shared#ClaudeCodeVersionTooOldErrorDetails">ClaudeCodeVersionTooOldErrorDetails</a>
- <a href="https://pkg.go.dev/github.com/anthropics/anthropic-sdk-go/v2/shared">shared</a>.<a href="https://pkg.go.dev/github.com/anthropics/anthropic-sdk-go/v2/shared#CMEKContextUnavailableErrorDetails">CMEKContextUnavailableErrorDetails</a>
- <a href="https://pkg.go.dev/github.com/anthropics/anthropic-sdk-go/v2/shared">shared</a>.<a href="https://pkg.go.dev/github.com/anthropics/anthropic-sdk-go/v2/shared#CMEKKeyDisabledErrorDetails">CMEKKeyDisabledErrorDetails</a>
- <a href="https://pkg.go.dev/github.com/anthropics/anthropic-sdk-go/v2/shared">shared</a>.<a href="https://pkg.go.dev/github.com/anthropics/anthropic-sdk-go/v2/shared#CMEKKeyNetworkBlockedErrorDetails">CMEKKeyNetworkBlockedErrorDetails</a>
- <a href="https://pkg.go.dev/github.com/anthropics/anthropic-sdk-go/v2/shared">shared</a>.<a href="https://pkg.go.dev/github.com/anthropics/anthropic-sdk-go/v2/shared#CMEKKeyUnreachableErrorDetails">CMEKKeyUnreachableErrorDetails</a>
- <a href="https://pkg.go.dev/github.com/anthropics/anthropic-sdk-go/v2/shared">shared</a>.<a href="https://pkg.go.dev/github.com/anthropics/anthropic-sdk-go/v2/shared#CMEKNotApprovedErrorDetails">CMEKNotApprovedErrorDetails</a>
- <a href="https://pkg.go.dev/github.com/anthropics/anthropic-sdk-go/v2/shared">shared</a>.<a href="https://pkg.go.dev/github.com/anthropics/anthropic-sdk-go/v2/shared#ContractSpendLimitReachedErrorDetails">ContractSpendLimitReachedErrorDetails</a>
- <a href="https://pkg.go.dev/github.com/anthropics/anthropic-sdk-go/v2/shared">shared</a>.<a href="https://pkg.go.dev/github.com/anthropics/anthropic-sdk-go/v2/shared#EnforcedSpendLimitReachedErrorDetails">EnforcedSpendLimitReachedErrorDetails</a>
- <a href="https://pkg.go.dev/github.com/anthropics/anthropic-sdk-go/v2/shared">shared</a>.<a href="https://pkg.go.dev/github.com/anthropics/anthropic-sdk-go/v2/shared#ErrorDetailsUnion">ErrorDetailsUnion</a>
- <a href="https://pkg.go.dev/github.com/anthropics/anthropic-sdk-go/v2/shared">shared</a>.<a href="https://pkg.go.dev/github.com/anthropics/anthropic-sdk-go/v2/shared#ErrorObjectUnion">ErrorObjectUnion</a>
- <a href="https://pkg.go.dev/github.com/anthropics/anthropic-sdk-go/v2/shared">shared</a>.<a href="https://pkg.go.dev/github.com/anthropics/anthropic-sdk-go/v2/shared#ErrorResponse">ErrorResponse</a>
- <a href="https://pkg.go.dev/github.com/anthropics/anthropic-sdk-go/v2/shared">shared</a>.<a href="https://pkg.go.dev/github.com/anthropics/anthropic-sdk-go/v2/shared#ErrorType">ErrorType</a>
- <a href="https://pkg.go.dev/github.com/anthropics/anthropic-sdk-go/v2/shared">shared</a>.<a href="https://pkg.go.dev/github.com/anthropics/anthropic-sdk-go/v2/shared#GatewayTimeoutErrorObject">GatewayTimeoutErrorObject</a>
- <a href="https://pkg.go.dev/github.com/anthropics/anthropic-sdk-go/v2/shared">shared</a>.<a href="https://pkg.go.dev/github.com/anthropics/anthropic-sdk-go/v2/shared#InferenceGeoRequiredErrorDetails">InferenceGeoRequiredErrorDetails</a>
- <a href="https://pkg.go.dev/github.com/anthropics/anthropic-sdk-go/v2/shared">shared</a>.<a href="https://pkg.go.dev/github.com/anthropics/anthropic-sdk-go/v2/shared#InvalidRequestErrorObject">InvalidRequestErrorObject</a>
- <a href="https://pkg.go.dev/github.com/anthropics/anthropic-sdk-go/v2/shared">shared</a>.<a href="https://pkg.go.dev/github.com/anthropics/anthropic-sdk-go/v2/shared#LinkedBillingRequiredErrorDetails">LinkedBillingRequiredErrorDetails</a>
- <a href="https://pkg.go.dev/github.com/anthropics/anthropic-sdk-go/v2/shared">shared</a>.<a href="https://pkg.go.dev/github.com/anthropics/anthropic-sdk-go/v2/shared#LinkedOrganizationBillingUnavailableErrorDetails">LinkedOrganizationBillingUnavailableErrorDetails</a>
- <a href="https://pkg.go.dev/github.com/anthropics/anthropic-sdk-go/v2/shared">shared</a>.<a href="https://pkg.go.dev/github.com/anthropics/anthropic-sdk-go/v2/shared#LinkedOrganizationSpendLimitReachedErrorDetails">LinkedOrganizationSpendLimitReachedErrorDetails</a>
- <a href="https://pkg.go.dev/github.com/anthropics/anthropic-sdk-go/v2/shared">shared</a>.<a href="https://pkg.go.dev/github.com/anthropics/anthropic-sdk-go/v2/shared#NotFoundErrorObject">NotFoundErrorObject</a>
- <a href="https://pkg.go.dev/github.com/anthropics/anthropic-sdk-go/v2/shared">shared</a>.<a href="https://pkg.go.dev/github.com/anthropics/anthropic-sdk-go/v2/shared#OrganizationMediaURLsDisabledErrorDetails">OrganizationMediaURLsDisabledErrorDetails</a>
- <a href="https://pkg.go.dev/github.com/anthropics/anthropic-sdk-go/v2/shared">shared</a>.<a href="https://pkg.go.dev/github.com/anthropics/anthropic-sdk-go/v2/shared#OrganizationOnHoldErrorDetails">OrganizationOnHoldErrorDetails</a>
- <a href="https://pkg.go.dev/github.com/anthropics/anthropic-sdk-go/v2/shared">shared</a>.<a href="https://pkg.go.dev/github.com/anthropics/anthropic-sdk-go/v2/shared#OrganizationTypeNotSupportedErrorDetails">OrganizationTypeNotSupportedErrorDetails</a>
- <a href="https://pkg.go.dev/github.com/anthropics/anthropic-sdk-go/v2/shared">shared</a>.<a href="https://pkg.go.dev/github.com/anthropics/anthropic-sdk-go/v2/shared#OrganizationURLFetchDisabledErrorDetails">OrganizationURLFetchDisabledErrorDetails</a>
- <a href="https://pkg.go.dev/github.com/anthropics/anthropic-sdk-go/v2/shared">shared</a>.<a href="https://pkg.go.dev/github.com/anthropics/anthropic-sdk-go/v2/shared#OverloadedErrorObject">OverloadedErrorObject</a>
- <a href="https://pkg.go.dev/github.com/anthropics/anthropic-sdk-go/v2/shared">shared</a>.<a href="https://pkg.go.dev/github.com/anthropics/anthropic-sdk-go/v2/shared#ParentOrganizationRequiredErrorDetails">ParentOrganizationRequiredErrorDetails</a>
- <a href="https://pkg.go.dev/github.com/anthropics/anthropic-sdk-go/v2/shared">shared</a>.<a href="https://pkg.go.dev/github.com/anthropics/anthropic-sdk-go/v2/shared#PermissionErrorObject">PermissionErrorObject</a>
- <a href="https://pkg.go.dev/github.com/anthropics/anthropic-sdk-go/v2/shared">shared</a>.<a href="https://pkg.go.dev/github.com/anthropics/anthropic-sdk-go/v2/shared#RampLimitExceededErrorDetails">RampLimitExceededErrorDetails</a>
- <a href="https://pkg.go.dev/github.com/anthropics/anthropic-sdk-go/v2/shared">shared</a>.<a href="https://pkg.go.dev/github.com/anthropics/anthropic-sdk-go/v2/shared#RateLimitErrorObject">RateLimitErrorObject</a>
- <a href="https://pkg.go.dev/github.com/anthropics/anthropic-sdk-go/v2/shared">shared</a>.<a href="https://pkg.go.dev/github.com/anthropics/anthropic-sdk-go/v2/shared#RequestBodyEncodingInvalidErrorDetails">RequestBodyEncodingInvalidErrorDetails</a>
- <a href="https://pkg.go.dev/github.com/anthropics/anthropic-sdk-go/v2/shared">shared</a>.<a href="https://pkg.go.dev/github.com/anthropics/anthropic-sdk-go/v2/shared#RequestBodyEncodingUnsupportedErrorDetails">RequestBodyEncodingUnsupportedErrorDetails</a>
- <a href="https://pkg.go.dev/github.com/anthropics/anthropic-sdk-go/v2/shared">shared</a>.<a href="https://pkg.go.dev/github.com/anthropics/anthropic-sdk-go/v2/shared#RequestBodyTooLargeAfterDecodingErrorDetails">RequestBodyTooLargeAfterDecodingErrorDetails</a>
- <a href="https://pkg.go.dev/github.com/anthropics/anthropic-sdk-go/v2/shared">shared</a>.<a href="https://pkg.go.dev/github.com/anthropics/anthropic-sdk-go/v2/shared#RequestJSONValuesLimitExceededErrorDetails">RequestJSONValuesLimitExceededErrorDetails</a>
- <a href="https://pkg.go.dev/github.com/anthropics/anthropic-sdk-go/v2/shared">shared</a>.<a href="https://pkg.go.dev/github.com/anthropics/anthropic-sdk-go/v2/shared#SandboxEgressRestrictedErrorDetails">SandboxEgressRestrictedErrorDetails</a>
- <a href="https://pkg.go.dev/github.com/anthropics/anthropic-sdk-go/v2/shared">shared</a>.<a href="https://pkg.go.dev/github.com/anthropics/anthropic-sdk-go/v2/shared#SkillNameTakenErrorDetails">SkillNameTakenErrorDetails</a>
- <a href="https://pkg.go.dev/github.com/anthropics/anthropic-sdk-go/v2/shared">shared</a>.<a href="https://pkg.go.dev/github.com/anthropics/anthropic-sdk-go/v2/shared#StorageNotReadyErrorDetails">StorageNotReadyErrorDetails</a>
- <a href="https://pkg.go.dev/github.com/anthropics/anthropic-sdk-go/v2/shared">shared</a>.<a href="https://pkg.go.dev/github.com/anthropics/anthropic-sdk-go/v2/shared#UnsupportedCharsetErrorDetails">UnsupportedCharsetErrorDetails</a>
- <a href="https://pkg.go.dev/github.com/anthropics/anthropic-sdk-go/v2/shared">shared</a>.<a href="https://pkg.go.dev/github.com/anthropics/anthropic-sdk-go/v2/shared#WorkspaceHumanReviewDisabledErrorDetails">WorkspaceHumanReviewDisabledErrorDetails</a>
- <a href="https://pkg.go.dev/github.com/anthropics/anthropic-sdk-go/v2">anthropic</a>.<a href="https://pkg.go.dev/github.com/anthropics/anthropic-sdk-go/v2#ErrorCode">ErrorCode</a>

# Messages

Params Types:

- <a href="https://pkg.go.dev/github.com/anthropics/anthropic-sdk-go/v2">anthropic</a>.<a href="https://pkg.go.dev/github.com/anthropics/anthropic-sdk-go/v2#AssistantMessageParam">AssistantMessageParam</a>
- <a href="https://pkg.go.dev/github.com/anthropics/anthropic-sdk-go/v2">anthropic</a>.<a href="https://pkg.go.dev/github.com/anthropics/anthropic-sdk-go/v2#Base64ImageSourceParam">Base64ImageSourceParam</a>
- <a href="https://pkg.go.dev/github.com/anthropics/anthropic-sdk-go/v2">anthropic</a>.<a href="https://pkg.go.dev/github.com/anthropics/anthropic-sdk-go/v2#Base64PDFSourceParam">Base64PDFSourceParam</a>
- <a href="https://pkg.go.dev/github.com/anthropics/anthropic-sdk-go/v2">anthropic</a>.<a href="https://pkg.go.dev/github.com/anthropics/anthropic-sdk-go/v2#BashCodeExecutionOutputBlockParam">BashCodeExecutionOutputBlockParam</a>
- <a href="https://pkg.go.dev/github.com/anthropics/anthropic-sdk-go/v2">anthropic</a>.<a href="https://pkg.go.dev/github.com/anthropics/anthropic-sdk-go/v2#BashCodeExecutionResultBlockParam">BashCodeExecutionResultBlockParam</a>
- <a href="https://pkg.go.dev/github.com/anthropics/anthropic-sdk-go/v2">anthropic</a>.<a href="https://pkg.go.dev/github.com/anthropics/anthropic-sdk-go/v2#BashCodeExecutionToolResultBlockParam">BashCodeExecutionToolResultBlockParam</a>
- <a href="https://pkg.go.dev/github.com/anthropics/anthropic-sdk-go/v2">anthropic</a>.<a href="https://pkg.go.dev/github.com/anthropics/anthropic-sdk-go/v2#BashCodeExecutionToolResultErrorCode">BashCodeExecutionToolResultErrorCode</a>
- <a href="https://pkg.go.dev/github.com/anthropics/anthropic-sdk-go/v2">anthropic</a>.<a href="https://pkg.go.dev/github.com/anthropics/anthropic-sdk-go/v2#BashCodeExecutionToolResultErrorParam">BashCodeExecutionToolResultErrorParam</a>
- <a href="https://pkg.go.dev/github.com/anthropics/anthropic-sdk-go/v2">anthropic</a>.<a href="https://pkg.go.dev/github.com/anthropics/anthropic-sdk-go/v2#BrowserCloseTabConfigParam">BrowserCloseTabConfigParam</a>
- <a href="https://pkg.go.dev/github.com/anthropics/anthropic-sdk-go/v2">anthropic</a>.<a href="https://pkg.go.dev/github.com/anthropics/anthropic-sdk-go/v2#BrowserDoubleClickConfigParam">BrowserDoubleClickConfigParam</a>
- <a href="https://pkg.go.dev/github.com/anthropics/anthropic-sdk-go/v2">anthropic</a>.<a href="https://pkg.go.dev/github.com/anthropics/anthropic-sdk-go/v2#BrowserFileUploadConfigParam">BrowserFileUploadConfigParam</a>
- <a href="https://pkg.go.dev/github.com/anthropics/anthropic-sdk-go/v2">anthropic</a>.<a href="https://pkg.go.dev/github.com/anthropics/anthropic-sdk-go/v2#BrowserFindConfigParam">BrowserFindConfigParam</a>
- <a href="https://pkg.go.dev/github.com/anthropics/anthropic-sdk-go/v2">anthropic</a>.<a href="https://pkg.go.dev/github.com/anthropics/anthropic-sdk-go/v2#BrowserFormInputConfigParam">BrowserFormInputConfigParam</a>
- <a href="https://pkg.go.dev/github.com/anthropics/anthropic-sdk-go/v2">anthropic</a>.<a href="https://pkg.go.dev/github.com/anthropics/anthropic-sdk-go/v2#BrowserGetPageTextConfigParam">BrowserGetPageTextConfigParam</a>
- <a href="https://pkg.go.dev/github.com/anthropics/anthropic-sdk-go/v2">anthropic</a>.<a href="https://pkg.go.dev/github.com/anthropics/anthropic-sdk-go/v2#BrowserHoldKeyConfigParam">BrowserHoldKeyConfigParam</a>
- <a href="https://pkg.go.dev/github.com/anthropics/anthropic-sdk-go/v2">anthropic</a>.<a href="https://pkg.go.dev/github.com/anthropics/anthropic-sdk-go/v2#BrowserHoverConfigParam">BrowserHoverConfigParam</a>
- <a href="https://pkg.go.dev/github.com/anthropics/anthropic-sdk-go/v2">anthropic</a>.<a href="https://pkg.go.dev/github.com/anthropics/anthropic-sdk-go/v2#BrowserJavascriptExecConfigParam">BrowserJavascriptExecConfigParam</a>
- <a href="https://pkg.go.dev/github.com/anthropics/anthropic-sdk-go/v2">anthropic</a>.<a href="https://pkg.go.dev/github.com/anthropics/anthropic-sdk-go/v2#BrowserKeyConfigParam">BrowserKeyConfigParam</a>
- <a href="https://pkg.go.dev/github.com/anthropics/anthropic-sdk-go/v2">anthropic</a>.<a href="https://pkg.go.dev/github.com/anthropics/anthropic-sdk-go/v2#BrowserLeftClickConfigParam">BrowserLeftClickConfigParam</a>
- <a href="https://pkg.go.dev/github.com/anthropics/anthropic-sdk-go/v2">anthropic</a>.<a href="https://pkg.go.dev/github.com/anthropics/anthropic-sdk-go/v2#BrowserLeftClickDragConfigParam">BrowserLeftClickDragConfigParam</a>
- <a href="https://pkg.go.dev/github.com/anthropics/anthropic-sdk-go/v2">anthropic</a>.<a href="https://pkg.go.dev/github.com/anthropics/anthropic-sdk-go/v2#BrowserLeftMouseDownConfigParam">BrowserLeftMouseDownConfigParam</a>
- <a href="https://pkg.go.dev/github.com/anthropics/anthropic-sdk-go/v2">anthropic</a>.<a href="https://pkg.go.dev/github.com/anthropics/anthropic-sdk-go/v2#BrowserLeftMouseUpConfigParam">BrowserLeftMouseUpConfigParam</a>
- <a href="https://pkg.go.dev/github.com/anthropics/anthropic-sdk-go/v2">anthropic</a>.<a href="https://pkg.go.dev/github.com/anthropics/anthropic-sdk-go/v2#BrowserListTabsConfigParam">BrowserListTabsConfigParam</a>
- <a href="https://pkg.go.dev/github.com/anthropics/anthropic-sdk-go/v2">anthropic</a>.<a href="https://pkg.go.dev/github.com/anthropics/anthropic-sdk-go/v2#BrowserMiddleClickConfigParam">BrowserMiddleClickConfigParam</a>
- <a href="https://pkg.go.dev/github.com/anthropics/anthropic-sdk-go/v2">anthropic</a>.<a href="https://pkg.go.dev/github.com/anthropics/anthropic-sdk-go/v2#BrowserMouseMoveConfigParam">BrowserMouseMoveConfigParam</a>
- <a href="https://pkg.go.dev/github.com/anthropics/anthropic-sdk-go/v2">anthropic</a>.<a href="https://pkg.go.dev/github.com/anthropics/anthropic-sdk-go/v2#BrowserNavigateConfigParam">BrowserNavigateConfigParam</a>
- <a href="https://pkg.go.dev/github.com/anthropics/anthropic-sdk-go/v2">anthropic</a>.<a href="https://pkg.go.dev/github.com/anthropics/anthropic-sdk-go/v2#BrowserNewTabConfigParam">BrowserNewTabConfigParam</a>
- <a href="https://pkg.go.dev/github.com/anthropics/anthropic-sdk-go/v2">anthropic</a>.<a href="https://pkg.go.dev/github.com/anthropics/anthropic-sdk-go/v2#BrowserReadConsoleConfigParam">BrowserReadConsoleConfigParam</a>
- <a href="https://pkg.go.dev/github.com/anthropics/anthropic-sdk-go/v2">anthropic</a>.<a href="https://pkg.go.dev/github.com/anthropics/anthropic-sdk-go/v2#BrowserReadNetworkConfigParam">BrowserReadNetworkConfigParam</a>
- <a href="https://pkg.go.dev/github.com/anthropics/anthropic-sdk-go/v2">anthropic</a>.<a href="https://pkg.go.dev/github.com/anthropics/anthropic-sdk-go/v2#BrowserReadPageConfigParam">BrowserReadPageConfigParam</a>
- <a href="https://pkg.go.dev/github.com/anthropics/anthropic-sdk-go/v2">anthropic</a>.<a href="https://pkg.go.dev/github.com/anthropics/anthropic-sdk-go/v2#BrowserRightClickConfigParam">BrowserRightClickConfigParam</a>
- <a href="https://pkg.go.dev/github.com/anthropics/anthropic-sdk-go/v2">anthropic</a>.<a href="https://pkg.go.dev/github.com/anthropics/anthropic-sdk-go/v2#BrowserScreenshotConfigParam">BrowserScreenshotConfigParam</a>
- <a href="https://pkg.go.dev/github.com/anthropics/anthropic-sdk-go/v2">anthropic</a>.<a href="https://pkg.go.dev/github.com/anthropics/anthropic-sdk-go/v2#BrowserScrollConfigParam">BrowserScrollConfigParam</a>
- <a href="https://pkg.go.dev/github.com/anthropics/anthropic-sdk-go/v2">anthropic</a>.<a href="https://pkg.go.dev/github.com/anthropics/anthropic-sdk-go/v2#BrowserScrollToConfigParam">BrowserScrollToConfigParam</a>
- <a href="https://pkg.go.dev/github.com/anthropics/anthropic-sdk-go/v2">anthropic</a>.<a href="https://pkg.go.dev/github.com/anthropics/anthropic-sdk-go/v2#BrowserStateBlockParam">BrowserStateBlockParam</a>
- <a href="https://pkg.go.dev/github.com/anthropics/anthropic-sdk-go/v2">anthropic</a>.<a href="https://pkg.go.dev/github.com/anthropics/anthropic-sdk-go/v2#BrowserStateChangeUnionParam">BrowserStateChangeUnionParam</a>
- <a href="https://pkg.go.dev/github.com/anthropics/anthropic-sdk-go/v2">anthropic</a>.<a href="https://pkg.go.dev/github.com/anthropics/anthropic-sdk-go/v2#BrowserStateChangeDownloadCompletedParam">BrowserStateChangeDownloadCompletedParam</a>
- <a href="https://pkg.go.dev/github.com/anthropics/anthropic-sdk-go/v2">anthropic</a>.<a href="https://pkg.go.dev/github.com/anthropics/anthropic-sdk-go/v2#BrowserStateChangeDownloadFailedParam">BrowserStateChangeDownloadFailedParam</a>
- <a href="https://pkg.go.dev/github.com/anthropics/anthropic-sdk-go/v2">anthropic</a>.<a href="https://pkg.go.dev/github.com/anthropics/anthropic-sdk-go/v2#BrowserStateChangeDownloadStartedParam">BrowserStateChangeDownloadStartedParam</a>
- <a href="https://pkg.go.dev/github.com/anthropics/anthropic-sdk-go/v2">anthropic</a>.<a href="https://pkg.go.dev/github.com/anthropics/anthropic-sdk-go/v2#BrowserStateChangeTabOpenedParam">BrowserStateChangeTabOpenedParam</a>
- <a href="https://pkg.go.dev/github.com/anthropics/anthropic-sdk-go/v2">anthropic</a>.<a href="https://pkg.go.dev/github.com/anthropics/anthropic-sdk-go/v2#BrowserStateTabEntryParam">BrowserStateTabEntryParam</a>
- <a href="https://pkg.go.dev/github.com/anthropics/anthropic-sdk-go/v2">anthropic</a>.<a href="https://pkg.go.dev/github.com/anthropics/anthropic-sdk-go/v2#BrowserSwitchTabConfigParam">BrowserSwitchTabConfigParam</a>
- <a href="https://pkg.go.dev/github.com/anthropics/anthropic-sdk-go/v2">anthropic</a>.<a href="https://pkg.go.dev/github.com/anthropics/anthropic-sdk-go/v2#BrowserToolset20260801Param">BrowserToolset20260801Param</a>
- <a href="https://pkg.go.dev/github.com/anthropics/anthropic-sdk-go/v2">anthropic</a>.<a href="https://pkg.go.dev/github.com/anthropics/anthropic-sdk-go/v2#BrowserToolsetConfigsParam">BrowserToolsetConfigsParam</a>
- <a href="https://pkg.go.dev/github.com/anthropics/anthropic-sdk-go/v2">anthropic</a>.<a href="https://pkg.go.dev/github.com/anthropics/anthropic-sdk-go/v2#BrowserTripleClickConfigParam">BrowserTripleClickConfigParam</a>
- <a href="https://pkg.go.dev/github.com/anthropics/anthropic-sdk-go/v2">anthropic</a>.<a href="https://pkg.go.dev/github.com/anthropics/anthropic-sdk-go/v2#BrowserTypeConfigParam">BrowserTypeConfigParam</a>
- <a href="https://pkg.go.dev/github.com/anthropics/anthropic-sdk-go/v2">anthropic</a>.<a href="https://pkg.go.dev/github.com/anthropics/anthropic-sdk-go/v2#BrowserWaitConfigParam">BrowserWaitConfigParam</a>
- <a href="https://pkg.go.dev/github.com/anthropics/anthropic-sdk-go/v2">anthropic</a>.<a href="https://pkg.go.dev/github.com/anthropics/anthropic-sdk-go/v2#BrowserZoomConfigParam">BrowserZoomConfigParam</a>
- <a href="https://pkg.go.dev/github.com/anthropics/anthropic-sdk-go/v2">anthropic</a>.<a href="https://pkg.go.dev/github.com/anthropics/anthropic-sdk-go/v2#CacheControlEphemeralParam">CacheControlEphemeralParam</a>
- <a href="https://pkg.go.dev/github.com/anthropics/anthropic-sdk-go/v2">anthropic</a>.<a href="https://pkg.go.dev/github.com/anthropics/anthropic-sdk-go/v2#CitationCharLocationParam">CitationCharLocationParam</a>
- <a href="https://pkg.go.dev/github.com/anthropics/anthropic-sdk-go/v2">anthropic</a>.<a href="https://pkg.go.dev/github.com/anthropics/anthropic-sdk-go/v2#CitationContentBlockLocationParam">CitationContentBlockLocationParam</a>
- <a href="https://pkg.go.dev/github.com/anthropics/anthropic-sdk-go/v2">anthropic</a>.<a href="https://pkg.go.dev/github.com/anthropics/anthropic-sdk-go/v2#CitationPageLocationParam">CitationPageLocationParam</a>
- <a href="https://pkg.go.dev/github.com/anthropics/anthropic-sdk-go/v2">anthropic</a>.<a href="https://pkg.go.dev/github.com/anthropics/anthropic-sdk-go/v2#CitationSearchResultLocationParam">CitationSearchResultLocationParam</a>
- <a href="https://pkg.go.dev/github.com/anthropics/anthropic-sdk-go/v2">anthropic</a>.<a href="https://pkg.go.dev/github.com/anthropics/anthropic-sdk-go/v2#CitationWebSearchResultLocationParam">CitationWebSearchResultLocationParam</a>
- <a href="https://pkg.go.dev/github.com/anthropics/anthropic-sdk-go/v2">anthropic</a>.<a href="https://pkg.go.dev/github.com/anthropics/anthropic-sdk-go/v2#CitationsConfigParam">CitationsConfigParam</a>
- <a href="https://pkg.go.dev/github.com/anthropics/anthropic-sdk-go/v2">anthropic</a>.<a href="https://pkg.go.dev/github.com/anthropics/anthropic-sdk-go/v2#CodeExecutionOutputBlockParam">CodeExecutionOutputBlockParam</a>
- <a href="https://pkg.go.dev/github.com/anthropics/anthropic-sdk-go/v2">anthropic</a>.<a href="https://pkg.go.dev/github.com/anthropics/anthropic-sdk-go/v2#CodeExecutionResultBlockParam">CodeExecutionResultBlockParam</a>
- <a href="https://pkg.go.dev/github.com/anthropics/anthropic-sdk-go/v2">anthropic</a>.<a href="https://pkg.go.dev/github.com/anthropics/anthropic-sdk-go/v2#CodeExecutionTool20250522Param">CodeExecutionTool20250522Param</a>
- <a href="https://pkg.go.dev/github.com/anthropics/anthropic-sdk-go/v2">anthropic</a>.<a href="https://pkg.go.dev/github.com/anthropics/anthropic-sdk-go/v2#CodeExecutionTool20250825Param">CodeExecutionTool20250825Param</a>
- <a href="https://pkg.go.dev/github.com/anthropics/anthropic-sdk-go/v2">anthropic</a>.<a href="https://pkg.go.dev/github.com/anthropics/anthropic-sdk-go/v2#CodeExecutionTool20260120Param">CodeExecutionTool20260120Param</a>
- <a href="https://pkg.go.dev/github.com/anthropics/anthropic-sdk-go/v2">anthropic</a>.<a href="https://pkg.go.dev/github.com/anthropics/anthropic-sdk-go/v2#CodeExecutionTool20260521Param">CodeExecutionTool20260521Param</a>
- <a href="https://pkg.go.dev/github.com/anthropics/anthropic-sdk-go/v2">anthropic</a>.<a href="https://pkg.go.dev/github.com/anthropics/anthropic-sdk-go/v2#CodeExecutionToolResultBlockParam">CodeExecutionToolResultBlockParam</a>
- <a href="https://pkg.go.dev/github.com/anthropics/anthropic-sdk-go/v2">anthropic</a>.<a href="https://pkg.go.dev/github.com/anthropics/anthropic-sdk-go/v2#CodeExecutionToolResultBlockParamContentUnion">CodeExecutionToolResultBlockParamContentUnion</a>
- <a href="https://pkg.go.dev/github.com/anthropics/anthropic-sdk-go/v2">anthropic</a>.<a href="https://pkg.go.dev/github.com/anthropics/anthropic-sdk-go/v2#CodeExecutionToolResultErrorCode">CodeExecutionToolResultErrorCode</a>
- <a href="https://pkg.go.dev/github.com/anthropics/anthropic-sdk-go/v2">anthropic</a>.<a href="https://pkg.go.dev/github.com/anthropics/anthropic-sdk-go/v2#CodeExecutionToolResultErrorParam">CodeExecutionToolResultErrorParam</a>
- <a href="https://pkg.go.dev/github.com/anthropics/anthropic-sdk-go/v2">anthropic</a>.<a href="https://pkg.go.dev/github.com/anthropics/anthropic-sdk-go/v2#ComputerCursorPositionConfigParam">ComputerCursorPositionConfigParam</a>
- <a href="https://pkg.go.dev/github.com/anthropics/anthropic-sdk-go/v2">anthropic</a>.<a href="https://pkg.go.dev/github.com/anthropics/anthropic-sdk-go/v2#ComputerDoubleClickConfigParam">ComputerDoubleClickConfigParam</a>
- <a href="https://pkg.go.dev/github.com/anthropics/anthropic-sdk-go/v2">anthropic</a>.<a href="https://pkg.go.dev/github.com/anthropics/anthropic-sdk-go/v2#ComputerHoldKeyConfigParam">ComputerHoldKeyConfigParam</a>
- <a href="https://pkg.go.dev/github.com/anthropics/anthropic-sdk-go/v2">anthropic</a>.<a href="https://pkg.go.dev/github.com/anthropics/anthropic-sdk-go/v2#ComputerKeyConfigParam">ComputerKeyConfigParam</a>
- <a href="https://pkg.go.dev/github.com/anthropics/anthropic-sdk-go/v2">anthropic</a>.<a href="https://pkg.go.dev/github.com/anthropics/anthropic-sdk-go/v2#ComputerLeftClickConfigParam">ComputerLeftClickConfigParam</a>
- <a href="https://pkg.go.dev/github.com/anthropics/anthropic-sdk-go/v2">anthropic</a>.<a href="https://pkg.go.dev/github.com/anthropics/anthropic-sdk-go/v2#ComputerLeftClickDragConfigParam">ComputerLeftClickDragConfigParam</a>
- <a href="https://pkg.go.dev/github.com/anthropics/anthropic-sdk-go/v2">anthropic</a>.<a href="https://pkg.go.dev/github.com/anthropics/anthropic-sdk-go/v2#ComputerLeftMouseDownConfigParam">ComputerLeftMouseDownConfigParam</a>
- <a href="https://pkg.go.dev/github.com/anthropics/anthropic-sdk-go/v2">anthropic</a>.<a href="https://pkg.go.dev/github.com/anthropics/anthropic-sdk-go/v2#ComputerLeftMouseUpConfigParam">ComputerLeftMouseUpConfigParam</a>
- <a href="https://pkg.go.dev/github.com/anthropics/anthropic-sdk-go/v2">anthropic</a>.<a href="https://pkg.go.dev/github.com/anthropics/anthropic-sdk-go/v2#ComputerMiddleClickConfigParam">ComputerMiddleClickConfigParam</a>
- <a href="https://pkg.go.dev/github.com/anthropics/anthropic-sdk-go/v2">anthropic</a>.<a href="https://pkg.go.dev/github.com/anthropics/anthropic-sdk-go/v2#ComputerMouseMoveConfigParam">ComputerMouseMoveConfigParam</a>
- <a href="https://pkg.go.dev/github.com/anthropics/anthropic-sdk-go/v2">anthropic</a>.<a href="https://pkg.go.dev/github.com/anthropics/anthropic-sdk-go/v2#ComputerRightClickConfigParam">ComputerRightClickConfigParam</a>
- <a href="https://pkg.go.dev/github.com/anthropics/anthropic-sdk-go/v2">anthropic</a>.<a href="https://pkg.go.dev/github.com/anthropics/anthropic-sdk-go/v2#ComputerScreenshotConfigParam">ComputerScreenshotConfigParam</a>
- <a href="https://pkg.go.dev/github.com/anthropics/anthropic-sdk-go/v2">anthropic</a>.<a href="https://pkg.go.dev/github.com/anthropics/anthropic-sdk-go/v2#ComputerScrollConfigParam">ComputerScrollConfigParam</a>
- <a href="https://pkg.go.dev/github.com/anthropics/anthropic-sdk-go/v2">anthropic</a>.<a href="https://pkg.go.dev/github.com/anthropics/anthropic-sdk-go/v2#ComputerToolset20260801Param">ComputerToolset20260801Param</a>
- <a href="https://pkg.go.dev/github.com/anthropics/anthropic-sdk-go/v2">anthropic</a>.<a href="https://pkg.go.dev/github.com/anthropics/anthropic-sdk-go/v2#ComputerToolsetConfigsParam">ComputerToolsetConfigsParam</a>
- <a href="https://pkg.go.dev/github.com/anthropics/anthropic-sdk-go/v2">anthropic</a>.<a href="https://pkg.go.dev/github.com/anthropics/anthropic-sdk-go/v2#ComputerTripleClickConfigParam">ComputerTripleClickConfigParam</a>
- <a href="https://pkg.go.dev/github.com/anthropics/anthropic-sdk-go/v2">anthropic</a>.<a href="https://pkg.go.dev/github.com/anthropics/anthropic-sdk-go/v2#ComputerTypeConfigParam">ComputerTypeConfigParam</a>
- <a href="https://pkg.go.dev/github.com/anthropics/anthropic-sdk-go/v2">anthropic</a>.<a href="https://pkg.go.dev/github.com/anthropics/anthropic-sdk-go/v2#ComputerWaitConfigParam">ComputerWaitConfigParam</a>
- <a href="https://pkg.go.dev/github.com/anthropics/anthropic-sdk-go/v2">anthropic</a>.<a href="https://pkg.go.dev/github.com/anthropics/anthropic-sdk-go/v2#ComputerZoomConfigParam">ComputerZoomConfigParam</a>
- <a href="https://pkg.go.dev/github.com/anthropics/anthropic-sdk-go/v2">anthropic</a>.<a href="https://pkg.go.dev/github.com/anthropics/anthropic-sdk-go/v2#ContainerParams">ContainerParams</a>
- <a href="https://pkg.go.dev/github.com/anthropics/anthropic-sdk-go/v2">anthropic</a>.<a href="https://pkg.go.dev/github.com/anthropics/anthropic-sdk-go/v2#ContainerUploadBlockParam">ContainerUploadBlockParam</a>
- <a href="https://pkg.go.dev/github.com/anthropics/anthropic-sdk-go/v2">anthropic</a>.<a href="https://pkg.go.dev/github.com/anthropics/anthropic-sdk-go/v2#ContentBlockParamUnion">ContentBlockParamUnion</a>
- <a href="https://pkg.go.dev/github.com/anthropics/anthropic-sdk-go/v2">anthropic</a>.<a href="https://pkg.go.dev/github.com/anthropics/anthropic-sdk-go/v2#ContentBlockSourceParam">ContentBlockSourceParam</a>
- <a href="https://pkg.go.dev/github.com/anthropics/anthropic-sdk-go/v2">anthropic</a>.<a href="https://pkg.go.dev/github.com/anthropics/anthropic-sdk-go/v2#ContentBlockSourceContentItemUnionParam">ContentBlockSourceContentItemUnionParam</a>
- <a href="https://pkg.go.dev/github.com/anthropics/anthropic-sdk-go/v2">anthropic</a>.<a href="https://pkg.go.dev/github.com/anthropics/anthropic-sdk-go/v2#DiagnosticsParam">DiagnosticsParam</a>
- <a href="https://pkg.go.dev/github.com/anthropics/anthropic-sdk-go/v2">anthropic</a>.<a href="https://pkg.go.dev/github.com/anthropics/anthropic-sdk-go/v2#DirectCallerParam">DirectCallerParam</a>
- <a href="https://pkg.go.dev/github.com/anthropics/anthropic-sdk-go/v2">anthropic</a>.<a href="https://pkg.go.dev/github.com/anthropics/anthropic-sdk-go/v2#DocumentBlockParam">DocumentBlockParam</a>
- <a href="https://pkg.go.dev/github.com/anthropics/anthropic-sdk-go/v2">anthropic</a>.<a href="https://pkg.go.dev/github.com/anthropics/anthropic-sdk-go/v2#EncryptedCodeExecutionResultBlockParam">EncryptedCodeExecutionResultBlockParam</a>
- <a href="https://pkg.go.dev/github.com/anthropics/anthropic-sdk-go/v2">anthropic</a>.<a href="https://pkg.go.dev/github.com/anthropics/anthropic-sdk-go/v2#FileDocumentSourceParam">FileDocumentSourceParam</a>
- <a href="https://pkg.go.dev/github.com/anthropics/anthropic-sdk-go/v2">anthropic</a>.<a href="https://pkg.go.dev/github.com/anthropics/anthropic-sdk-go/v2#FileImageSourceParam">FileImageSourceParam</a>
- <a href="https://pkg.go.dev/github.com/anthropics/anthropic-sdk-go/v2">anthropic</a>.<a href="https://pkg.go.dev/github.com/anthropics/anthropic-sdk-go/v2#ImageBlockParam">ImageBlockParam</a>
- <a href="https://pkg.go.dev/github.com/anthropics/anthropic-sdk-go/v2">anthropic</a>.<a href="https://pkg.go.dev/github.com/anthropics/anthropic-sdk-go/v2#ImageTransformationsParam">ImageTransformationsParam</a>
- <a href="https://pkg.go.dev/github.com/anthropics/anthropic-sdk-go/v2">anthropic</a>.<a href="https://pkg.go.dev/github.com/anthropics/anthropic-sdk-go/v2#JSONOutputFormatParam">JSONOutputFormatParam</a>
- <a href="https://pkg.go.dev/github.com/anthropics/anthropic-sdk-go/v2">anthropic</a>.<a href="https://pkg.go.dev/github.com/anthropics/anthropic-sdk-go/v2#MemoryTool20250818Param">MemoryTool20250818Param</a>
- <a href="https://pkg.go.dev/github.com/anthropics/anthropic-sdk-go/v2">anthropic</a>.<a href="https://pkg.go.dev/github.com/anthropics/anthropic-sdk-go/v2#[]ContentBlockParamUnion">[]ContentBlockParamUnion</a>
- <a href="https://pkg.go.dev/github.com/anthropics/anthropic-sdk-go/v2">anthropic</a>.<a href="https://pkg.go.dev/github.com/anthropics/anthropic-sdk-go/v2#MessageCountTokensToolUnionParam">MessageCountTokensToolUnionParam</a>
- <a href="https://pkg.go.dev/github.com/anthropics/anthropic-sdk-go/v2">anthropic</a>.<a href="https://pkg.go.dev/github.com/anthropics/anthropic-sdk-go/v2#MessageCreateParamsContainerUnion">MessageCreateParamsContainerUnion</a>
- <a href="https://pkg.go.dev/github.com/anthropics/anthropic-sdk-go/v2">anthropic</a>.<a href="https://pkg.go.dev/github.com/anthropics/anthropic-sdk-go/v2#MessageParam">MessageParam</a>
- <a href="https://pkg.go.dev/github.com/anthropics/anthropic-sdk-go/v2">anthropic</a>.<a href="https://pkg.go.dev/github.com/anthropics/anthropic-sdk-go/v2#MetadataParam">MetadataParam</a>
- <a href="https://pkg.go.dev/github.com/anthropics/anthropic-sdk-go/v2">anthropic</a>.<a href="https://pkg.go.dev/github.com/anthropics/anthropic-sdk-go/v2#Model">Model</a>
- <a href="https://pkg.go.dev/github.com/anthropics/anthropic-sdk-go/v2">anthropic</a>.<a href="https://pkg.go.dev/github.com/anthropics/anthropic-sdk-go/v2#OutputConfigParam">OutputConfigParam</a>
- <a href="https://pkg.go.dev/github.com/anthropics/anthropic-sdk-go/v2">anthropic</a>.<a href="https://pkg.go.dev/github.com/anthropics/anthropic-sdk-go/v2#PlainTextSourceParam">PlainTextSourceParam</a>
- <a href="https://pkg.go.dev/github.com/anthropics/anthropic-sdk-go/v2">anthropic</a>.<a href="https://pkg.go.dev/github.com/anthropics/anthropic-sdk-go/v2#RedactedThinkingBlockParam">RedactedThinkingBlockParam</a>
- <a href="https://pkg.go.dev/github.com/anthropics/anthropic-sdk-go/v2">anthropic</a>.<a href="https://pkg.go.dev/github.com/anthropics/anthropic-sdk-go/v2#SearchResultBlockParam">SearchResultBlockParam</a>
- <a href="https://pkg.go.dev/github.com/anthropics/anthropic-sdk-go/v2">anthropic</a>.<a href="https://pkg.go.dev/github.com/anthropics/anthropic-sdk-go/v2#ServerToolCallerParam">ServerToolCallerParam</a>
- <a href="https://pkg.go.dev/github.com/anthropics/anthropic-sdk-go/v2">anthropic</a>.<a href="https://pkg.go.dev/github.com/anthropics/anthropic-sdk-go/v2#ServerToolCaller20260120Param">ServerToolCaller20260120Param</a>
- <a href="https://pkg.go.dev/github.com/anthropics/anthropic-sdk-go/v2">anthropic</a>.<a href="https://pkg.go.dev/github.com/anthropics/anthropic-sdk-go/v2#ServerToolUseBlockParam">ServerToolUseBlockParam</a>
- <a href="https://pkg.go.dev/github.com/anthropics/anthropic-sdk-go/v2">anthropic</a>.<a href="https://pkg.go.dev/github.com/anthropics/anthropic-sdk-go/v2#SkillParams">SkillParams</a>
- <a href="https://pkg.go.dev/github.com/anthropics/anthropic-sdk-go/v2">anthropic</a>.<a href="https://pkg.go.dev/github.com/anthropics/anthropic-sdk-go/v2#SystemMessageParam">SystemMessageParam</a>
- <a href="https://pkg.go.dev/github.com/anthropics/anthropic-sdk-go/v2">anthropic</a>.<a href="https://pkg.go.dev/github.com/anthropics/anthropic-sdk-go/v2#TextBlockParam">TextBlockParam</a>
- <a href="https://pkg.go.dev/github.com/anthropics/anthropic-sdk-go/v2">anthropic</a>.<a href="https://pkg.go.dev/github.com/anthropics/anthropic-sdk-go/v2#TextCitationParamUnion">TextCitationParamUnion</a>
- <a href="https://pkg.go.dev/github.com/anthropics/anthropic-sdk-go/v2">anthropic</a>.<a href="https://pkg.go.dev/github.com/anthropics/anthropic-sdk-go/v2#TextEditorCodeExecutionCreateResultBlockParam">TextEditorCodeExecutionCreateResultBlockParam</a>
- <a href="https://pkg.go.dev/github.com/anthropics/anthropic-sdk-go/v2">anthropic</a>.<a href="https://pkg.go.dev/github.com/anthropics/anthropic-sdk-go/v2#TextEditorCodeExecutionStrReplaceResultBlockParam">TextEditorCodeExecutionStrReplaceResultBlockParam</a>
- <a href="https://pkg.go.dev/github.com/anthropics/anthropic-sdk-go/v2">anthropic</a>.<a href="https://pkg.go.dev/github.com/anthropics/anthropic-sdk-go/v2#TextEditorCodeExecutionToolResultBlockParam">TextEditorCodeExecutionToolResultBlockParam</a>
- <a href="https://pkg.go.dev/github.com/anthropics/anthropic-sdk-go/v2">anthropic</a>.<a href="https://pkg.go.dev/github.com/anthropics/anthropic-sdk-go/v2#TextEditorCodeExecutionToolResultErrorCode">TextEditorCodeExecutionToolResultErrorCode</a>
- <a href="https://pkg.go.dev/github.com/anthropics/anthropic-sdk-go/v2">anthropic</a>.<a href="https://pkg.go.dev/github.com/anthropics/anthropic-sdk-go/v2#TextEditorCodeExecutionToolResultErrorParam">TextEditorCodeExecutionToolResultErrorParam</a>
- <a href="https://pkg.go.dev/github.com/anthropics/anthropic-sdk-go/v2">anthropic</a>.<a href="https://pkg.go.dev/github.com/anthropics/anthropic-sdk-go/v2#TextEditorCodeExecutionViewResultBlockParam">TextEditorCodeExecutionViewResultBlockParam</a>
- <a href="https://pkg.go.dev/github.com/anthropics/anthropic-sdk-go/v2">anthropic</a>.<a href="https://pkg.go.dev/github.com/anthropics/anthropic-sdk-go/v2#ThinkingBlockParam">ThinkingBlockParam</a>
- <a href="https://pkg.go.dev/github.com/anthropics/anthropic-sdk-go/v2">anthropic</a>.<a href="https://pkg.go.dev/github.com/anthropics/anthropic-sdk-go/v2#ThinkingConfigAdaptiveParam">ThinkingConfigAdaptiveParam</a>
- <a href="https://pkg.go.dev/github.com/anthropics/anthropic-sdk-go/v2">anthropic</a>.<a href="https://pkg.go.dev/github.com/anthropics/anthropic-sdk-go/v2#ThinkingConfigBetweenToolsParam">ThinkingConfigBetweenToolsParam</a>
- <a href="https://pkg.go.dev/github.com/anthropics/anthropic-sdk-go/v2">anthropic</a>.<a href="https://pkg.go.dev/github.com/anthropics/anthropic-sdk-go/v2#ThinkingConfigDisabledParam">ThinkingConfigDisabledParam</a>
- <a href="https://pkg.go.dev/github.com/anthropics/anthropic-sdk-go/v2">anthropic</a>.<a href="https://pkg.go.dev/github.com/anthropics/anthropic-sdk-go/v2#ThinkingConfigEnabledParam">ThinkingConfigEnabledParam</a>
- <a href="https://pkg.go.dev/github.com/anthropics/anthropic-sdk-go/v2">anthropic</a>.<a href="https://pkg.go.dev/github.com/anthropics/anthropic-sdk-go/v2#ThinkingConfigParamUnion">ThinkingConfigParamUnion</a>
- <a href="https://pkg.go.dev/github.com/anthropics/anthropic-sdk-go/v2">anthropic</a>.<a href="https://pkg.go.dev/github.com/anthropics/anthropic-sdk-go/v2#ToolParam">ToolParam</a>
- <a href="https://pkg.go.dev/github.com/anthropics/anthropic-sdk-go/v2">anthropic</a>.<a href="https://pkg.go.dev/github.com/anthropics/anthropic-sdk-go/v2#ToolBash20250124Param">ToolBash20250124Param</a>
- <a href="https://pkg.go.dev/github.com/anthropics/anthropic-sdk-go/v2">anthropic</a>.<a href="https://pkg.go.dev/github.com/anthropics/anthropic-sdk-go/v2#ToolChoiceUnionParam">ToolChoiceUnionParam</a>
- <a href="https://pkg.go.dev/github.com/anthropics/anthropic-sdk-go/v2">anthropic</a>.<a href="https://pkg.go.dev/github.com/anthropics/anthropic-sdk-go/v2#ToolChoiceAnyParam">ToolChoiceAnyParam</a>
- <a href="https://pkg.go.dev/github.com/anthropics/anthropic-sdk-go/v2">anthropic</a>.<a href="https://pkg.go.dev/github.com/anthropics/anthropic-sdk-go/v2#ToolChoiceAutoParam">ToolChoiceAutoParam</a>
- <a href="https://pkg.go.dev/github.com/anthropics/anthropic-sdk-go/v2">anthropic</a>.<a href="https://pkg.go.dev/github.com/anthropics/anthropic-sdk-go/v2#ToolChoiceNoneParam">ToolChoiceNoneParam</a>
- <a href="https://pkg.go.dev/github.com/anthropics/anthropic-sdk-go/v2">anthropic</a>.<a href="https://pkg.go.dev/github.com/anthropics/anthropic-sdk-go/v2#ToolChoiceToolParam">ToolChoiceToolParam</a>
- <a href="https://pkg.go.dev/github.com/anthropics/anthropic-sdk-go/v2">anthropic</a>.<a href="https://pkg.go.dev/github.com/anthropics/anthropic-sdk-go/v2#ToolReferenceBlockParam">ToolReferenceBlockParam</a>
- <a href="https://pkg.go.dev/github.com/anthropics/anthropic-sdk-go/v2">anthropic</a>.<a href="https://pkg.go.dev/github.com/anthropics/anthropic-sdk-go/v2#ToolResultBlockParam">ToolResultBlockParam</a>
- <a href="https://pkg.go.dev/github.com/anthropics/anthropic-sdk-go/v2">anthropic</a>.<a href="https://pkg.go.dev/github.com/anthropics/anthropic-sdk-go/v2#ToolSearchToolBm25_20251119Param">ToolSearchToolBm25_20251119Param</a>
- <a href="https://pkg.go.dev/github.com/anthropics/anthropic-sdk-go/v2">anthropic</a>.<a href="https://pkg.go.dev/github.com/anthropics/anthropic-sdk-go/v2#ToolSearchToolRegex20251119Param">ToolSearchToolRegex20251119Param</a>
- <a href="https://pkg.go.dev/github.com/anthropics/anthropic-sdk-go/v2">anthropic</a>.<a href="https://pkg.go.dev/github.com/anthropics/anthropic-sdk-go/v2#ToolSearchToolResultBlockParam">ToolSearchToolResultBlockParam</a>
- <a href="https://pkg.go.dev/github.com/anthropics/anthropic-sdk-go/v2">anthropic</a>.<a href="https://pkg.go.dev/github.com/anthropics/anthropic-sdk-go/v2#ToolSearchToolResultErrorCode">ToolSearchToolResultErrorCode</a>
- <a href="https://pkg.go.dev/github.com/anthropics/anthropic-sdk-go/v2">anthropic</a>.<a href="https://pkg.go.dev/github.com/anthropics/anthropic-sdk-go/v2#ToolSearchToolResultErrorParam">ToolSearchToolResultErrorParam</a>
- <a href="https://pkg.go.dev/github.com/anthropics/anthropic-sdk-go/v2">anthropic</a>.<a href="https://pkg.go.dev/github.com/anthropics/anthropic-sdk-go/v2#ToolSearchToolSearchResultBlockParam">ToolSearchToolSearchResultBlockParam</a>
- <a href="https://pkg.go.dev/github.com/anthropics/anthropic-sdk-go/v2">anthropic</a>.<a href="https://pkg.go.dev/github.com/anthropics/anthropic-sdk-go/v2#ToolTextEditor20250124Param">ToolTextEditor20250124Param</a>
- <a href="https://pkg.go.dev/github.com/anthropics/anthropic-sdk-go/v2">anthropic</a>.<a href="https://pkg.go.dev/github.com/anthropics/anthropic-sdk-go/v2#ToolTextEditor20250429Param">ToolTextEditor20250429Param</a>
- <a href="https://pkg.go.dev/github.com/anthropics/anthropic-sdk-go/v2">anthropic</a>.<a href="https://pkg.go.dev/github.com/anthropics/anthropic-sdk-go/v2#ToolTextEditor20250728Param">ToolTextEditor20250728Param</a>
- <a href="https://pkg.go.dev/github.com/anthropics/anthropic-sdk-go/v2">anthropic</a>.<a href="https://pkg.go.dev/github.com/anthropics/anthropic-sdk-go/v2#ToolUnionParam">ToolUnionParam</a>
- <a href="https://pkg.go.dev/github.com/anthropics/anthropic-sdk-go/v2">anthropic</a>.<a href="https://pkg.go.dev/github.com/anthropics/anthropic-sdk-go/v2#ToolUseBlockParam">ToolUseBlockParam</a>
- <a href="https://pkg.go.dev/github.com/anthropics/anthropic-sdk-go/v2">anthropic</a>.<a href="https://pkg.go.dev/github.com/anthropics/anthropic-sdk-go/v2#URLImageSourceParam">URLImageSourceParam</a>
- <a href="https://pkg.go.dev/github.com/anthropics/anthropic-sdk-go/v2">anthropic</a>.<a href="https://pkg.go.dev/github.com/anthropics/anthropic-sdk-go/v2#URLPDFSourceParam">URLPDFSourceParam</a>
- <a href="https://pkg.go.dev/github.com/anthropics/anthropic-sdk-go/v2">anthropic</a>.<a href="https://pkg.go.dev/github.com/anthropics/anthropic-sdk-go/v2#UserLocationParam">UserLocationParam</a>
- <a href="https://pkg.go.dev/github.com/anthropics/anthropic-sdk-go/v2">anthropic</a>.<a href="https://pkg.go.dev/github.com/anthropics/anthropic-sdk-go/v2#UserMessageParam">UserMessageParam</a>
- <a href="https://pkg.go.dev/github.com/anthropics/anthropic-sdk-go/v2">anthropic</a>.<a href="https://pkg.go.dev/github.com/anthropics/anthropic-sdk-go/v2#WaitTool20261101Param">WaitTool20261101Param</a>
- <a href="https://pkg.go.dev/github.com/anthropics/anthropic-sdk-go/v2">anthropic</a>.<a href="https://pkg.go.dev/github.com/anthropics/anthropic-sdk-go/v2#WebFetchBlockParam">WebFetchBlockParam</a>
- <a href="https://pkg.go.dev/github.com/anthropics/anthropic-sdk-go/v2">anthropic</a>.<a href="https://pkg.go.dev/github.com/anthropics/anthropic-sdk-go/v2#WebFetchTool20250910Param">WebFetchTool20250910Param</a>
- <a href="https://pkg.go.dev/github.com/anthropics/anthropic-sdk-go/v2">anthropic</a>.<a href="https://pkg.go.dev/github.com/anthropics/anthropic-sdk-go/v2#WebFetchTool20260209Param">WebFetchTool20260209Param</a>
- <a href="https://pkg.go.dev/github.com/anthropics/anthropic-sdk-go/v2">anthropic</a>.<a href="https://pkg.go.dev/github.com/anthropics/anthropic-sdk-go/v2#WebFetchTool20260309Param">WebFetchTool20260309Param</a>
- <a href="https://pkg.go.dev/github.com/anthropics/anthropic-sdk-go/v2">anthropic</a>.<a href="https://pkg.go.dev/github.com/anthropics/anthropic-sdk-go/v2#WebFetchTool20260318Param">WebFetchTool20260318Param</a>
- <a href="https://pkg.go.dev/github.com/anthropics/anthropic-sdk-go/v2">anthropic</a>.<a href="https://pkg.go.dev/github.com/anthropics/anthropic-sdk-go/v2#WebFetchToolResultBlockParam">WebFetchToolResultBlockParam</a>
- <a href="https://pkg.go.dev/github.com/anthropics/anthropic-sdk-go/v2">anthropic</a>.<a href="https://pkg.go.dev/github.com/anthropics/anthropic-sdk-go/v2#WebFetchToolResultErrorBlockParam">WebFetchToolResultErrorBlockParam</a>
- <a href="https://pkg.go.dev/github.com/anthropics/anthropic-sdk-go/v2">anthropic</a>.<a href="https://pkg.go.dev/github.com/anthropics/anthropic-sdk-go/v2#WebFetchToolResultErrorCode">WebFetchToolResultErrorCode</a>
- <a href="https://pkg.go.dev/github.com/anthropics/anthropic-sdk-go/v2">anthropic</a>.<a href="https://pkg.go.dev/github.com/anthropics/anthropic-sdk-go/v2#WebFetchURLSourceAllParam">WebFetchURLSourceAllParam</a>
- <a href="https://pkg.go.dev/github.com/anthropics/anthropic-sdk-go/v2">anthropic</a>.<a href="https://pkg.go.dev/github.com/anthropics/anthropic-sdk-go/v2#WebFetchURLSourceExceptParam">WebFetchURLSourceExceptParam</a>
- <a href="https://pkg.go.dev/github.com/anthropics/anthropic-sdk-go/v2">anthropic</a>.<a href="https://pkg.go.dev/github.com/anthropics/anthropic-sdk-go/v2#WebFetchURLSourceNoneParam">WebFetchURLSourceNoneParam</a>
- <a href="https://pkg.go.dev/github.com/anthropics/anthropic-sdk-go/v2">anthropic</a>.<a href="https://pkg.go.dev/github.com/anthropics/anthropic-sdk-go/v2#WebFetchURLSourceOnlyParam">WebFetchURLSourceOnlyParam</a>
- <a href="https://pkg.go.dev/github.com/anthropics/anthropic-sdk-go/v2">anthropic</a>.<a href="https://pkg.go.dev/github.com/anthropics/anthropic-sdk-go/v2#WebFetchURLSourceToolReferenceParam">WebFetchURLSourceToolReferenceParam</a>
- <a href="https://pkg.go.dev/github.com/anthropics/anthropic-sdk-go/v2">anthropic</a>.<a href="https://pkg.go.dev/github.com/anthropics/anthropic-sdk-go/v2#WebFetchURLSourcesParam">WebFetchURLSourcesParam</a>
- <a href="https://pkg.go.dev/github.com/anthropics/anthropic-sdk-go/v2">anthropic</a>.<a href="https://pkg.go.dev/github.com/anthropics/anthropic-sdk-go/v2#WebSearchResultBlockParam">WebSearchResultBlockParam</a>
- <a href="https://pkg.go.dev/github.com/anthropics/anthropic-sdk-go/v2">anthropic</a>.<a href="https://pkg.go.dev/github.com/anthropics/anthropic-sdk-go/v2#WebSearchTool20250305Param">WebSearchTool20250305Param</a>
- <a href="https://pkg.go.dev/github.com/anthropics/anthropic-sdk-go/v2">anthropic</a>.<a href="https://pkg.go.dev/github.com/anthropics/anthropic-sdk-go/v2#WebSearchTool20260209Param">WebSearchTool20260209Param</a>
- <a href="https://pkg.go.dev/github.com/anthropics/anthropic-sdk-go/v2">anthropic</a>.<a href="https://pkg.go.dev/github.com/anthropics/anthropic-sdk-go/v2#WebSearchTool20260318Param">WebSearchTool20260318Param</a>
- <a href="https://pkg.go.dev/github.com/anthropics/anthropic-sdk-go/v2">anthropic</a>.<a href="https://pkg.go.dev/github.com/anthropics/anthropic-sdk-go/v2#WebSearchToolRequestErrorObjectParam">WebSearchToolRequestErrorObjectParam</a>
- <a href="https://pkg.go.dev/github.com/anthropics/anthropic-sdk-go/v2">anthropic</a>.<a href="https://pkg.go.dev/github.com/anthropics/anthropic-sdk-go/v2#WebSearchToolResultBlockParam">WebSearchToolResultBlockParam</a>
- <a href="https://pkg.go.dev/github.com/anthropics/anthropic-sdk-go/v2">anthropic</a>.<a href="https://pkg.go.dev/github.com/anthropics/anthropic-sdk-go/v2#WebSearchToolResultBlockParamContentUnion">WebSearchToolResultBlockParamContentUnion</a>
- <a href="https://pkg.go.dev/github.com/anthropics/anthropic-sdk-go/v2">anthropic</a>.<a href="https://pkg.go.dev/github.com/anthropics/anthropic-sdk-go/v2#WebSearchToolResultErrorCode">WebSearchToolResultErrorCode</a>

Response Types:

- <a href="https://pkg.go.dev/github.com/anthropics/anthropic-sdk-go/v2">anthropic</a>.<a href="https://pkg.go.dev/github.com/anthropics/anthropic-sdk-go/v2#AvailableToolsLimitExceededErrorDetails">AvailableToolsLimitExceededErrorDetails</a>
- <a href="https://pkg.go.dev/github.com/anthropics/anthropic-sdk-go/v2">anthropic</a>.<a href="https://pkg.go.dev/github.com/anthropics/anthropic-sdk-go/v2#Base64PDFSource">Base64PDFSource</a>
- <a href="https://pkg.go.dev/github.com/anthropics/anthropic-sdk-go/v2">anthropic</a>.<a href="https://pkg.go.dev/github.com/anthropics/anthropic-sdk-go/v2#BashCodeExecutionOutputBlock">BashCodeExecutionOutputBlock</a>
- <a href="https://pkg.go.dev/github.com/anthropics/anthropic-sdk-go/v2">anthropic</a>.<a href="https://pkg.go.dev/github.com/anthropics/anthropic-sdk-go/v2#BashCodeExecutionResultBlock">BashCodeExecutionResultBlock</a>
- <a href="https://pkg.go.dev/github.com/anthropics/anthropic-sdk-go/v2">anthropic</a>.<a href="https://pkg.go.dev/github.com/anthropics/anthropic-sdk-go/v2#BashCodeExecutionToolResultBlock">BashCodeExecutionToolResultBlock</a>
- <a href="https://pkg.go.dev/github.com/anthropics/anthropic-sdk-go/v2">anthropic</a>.<a href="https://pkg.go.dev/github.com/anthropics/anthropic-sdk-go/v2#BashCodeExecutionToolResultErrorCode">BashCodeExecutionToolResultErrorCode</a>
- <a href="https://pkg.go.dev/github.com/anthropics/anthropic-sdk-go/v2">anthropic</a>.<a href="https://pkg.go.dev/github.com/anthropics/anthropic-sdk-go/v2#BashCodeExecutionToolResultErrorObject">BashCodeExecutionToolResultErrorObject</a>
- <a href="https://pkg.go.dev/github.com/anthropics/anthropic-sdk-go/v2">anthropic</a>.<a href="https://pkg.go.dev/github.com/anthropics/anthropic-sdk-go/v2#BrowserClickTargetUnion">BrowserClickTargetUnion</a>
- <a href="https://pkg.go.dev/github.com/anthropics/anthropic-sdk-go/v2">anthropic</a>.<a href="https://pkg.go.dev/github.com/anthropics/anthropic-sdk-go/v2#BrowserCloseTabInput">BrowserCloseTabInput</a>
- <a href="https://pkg.go.dev/github.com/anthropics/anthropic-sdk-go/v2">anthropic</a>.<a href="https://pkg.go.dev/github.com/anthropics/anthropic-sdk-go/v2#BrowserCloseTabToolUseBlock">BrowserCloseTabToolUseBlock</a>
- <a href="https://pkg.go.dev/github.com/anthropics/anthropic-sdk-go/v2">anthropic</a>.<a href="https://pkg.go.dev/github.com/anthropics/anthropic-sdk-go/v2#BrowserCoordinateTarget">BrowserCoordinateTarget</a>
- <a href="https://pkg.go.dev/github.com/anthropics/anthropic-sdk-go/v2">anthropic</a>.<a href="https://pkg.go.dev/github.com/anthropics/anthropic-sdk-go/v2#BrowserDoubleClickInput">BrowserDoubleClickInput</a>
- <a href="https://pkg.go.dev/github.com/anthropics/anthropic-sdk-go/v2">anthropic</a>.<a href="https://pkg.go.dev/github.com/anthropics/anthropic-sdk-go/v2#BrowserDoubleClickToolUseBlock">BrowserDoubleClickToolUseBlock</a>
- <a href="https://pkg.go.dev/github.com/anthropics/anthropic-sdk-go/v2">anthropic</a>.<a href="https://pkg.go.dev/github.com/anthropics/anthropic-sdk-go/v2#BrowserFileUploadInput">BrowserFileUploadInput</a>
- <a href="https://pkg.go.dev/github.com/anthropics/anthropic-sdk-go/v2">anthropic</a>.<a href="https://pkg.go.dev/github.com/anthropics/anthropic-sdk-go/v2#BrowserFileUploadToolUseBlock">BrowserFileUploadToolUseBlock</a>
- <a href="https://pkg.go.dev/github.com/anthropics/anthropic-sdk-go/v2">anthropic</a>.<a href="https://pkg.go.dev/github.com/anthropics/anthropic-sdk-go/v2#BrowserFindInput">BrowserFindInput</a>
- <a href="https://pkg.go.dev/github.com/anthropics/anthropic-sdk-go/v2">anthropic</a>.<a href="https://pkg.go.dev/github.com/anthropics/anthropic-sdk-go/v2#BrowserFindToolUseBlock">BrowserFindToolUseBlock</a>
- <a href="https://pkg.go.dev/github.com/anthropics/anthropic-sdk-go/v2">anthropic</a>.<a href="https://pkg.go.dev/github.com/anthropics/anthropic-sdk-go/v2#BrowserFormInputInput">BrowserFormInputInput</a>
- <a href="https://pkg.go.dev/github.com/anthropics/anthropic-sdk-go/v2">anthropic</a>.<a href="https://pkg.go.dev/github.com/anthropics/anthropic-sdk-go/v2#BrowserFormInputToolUseBlock">BrowserFormInputToolUseBlock</a>
- <a href="https://pkg.go.dev/github.com/anthropics/anthropic-sdk-go/v2">anthropic</a>.<a href="https://pkg.go.dev/github.com/anthropics/anthropic-sdk-go/v2#BrowserFormInputValueUnion">BrowserFormInputValueUnion</a>
- <a href="https://pkg.go.dev/github.com/anthropics/anthropic-sdk-go/v2">anthropic</a>.<a href="https://pkg.go.dev/github.com/anthropics/anthropic-sdk-go/v2#BrowserGetPageTextInput">BrowserGetPageTextInput</a>
- <a href="https://pkg.go.dev/github.com/anthropics/anthropic-sdk-go/v2">anthropic</a>.<a href="https://pkg.go.dev/github.com/anthropics/anthropic-sdk-go/v2#BrowserGetPageTextToolUseBlock">BrowserGetPageTextToolUseBlock</a>
- <a href="https://pkg.go.dev/github.com/anthropics/anthropic-sdk-go/v2">anthropic</a>.<a href="https://pkg.go.dev/github.com/anthropics/anthropic-sdk-go/v2#BrowserHoldKeyInput">BrowserHoldKeyInput</a>
- <a href="https://pkg.go.dev/github.com/anthropics/anthropic-sdk-go/v2">anthropic</a>.<a href="https://pkg.go.dev/github.com/anthropics/anthropic-sdk-go/v2#BrowserHoldKeyToolUseBlock">BrowserHoldKeyToolUseBlock</a>
- <a href="https://pkg.go.dev/github.com/anthropics/anthropic-sdk-go/v2">anthropic</a>.<a href="https://pkg.go.dev/github.com/anthropics/anthropic-sdk-go/v2#BrowserHoverInput">BrowserHoverInput</a>
- <a href="https://pkg.go.dev/github.com/anthropics/anthropic-sdk-go/v2">anthropic</a>.<a href="https://pkg.go.dev/github.com/anthropics/anthropic-sdk-go/v2#BrowserHoverToolUseBlock">BrowserHoverToolUseBlock</a>
- <a href="https://pkg.go.dev/github.com/anthropics/anthropic-sdk-go/v2">anthropic</a>.<a href="https://pkg.go.dev/github.com/anthropics/anthropic-sdk-go/v2#BrowserJavascriptExecInput">BrowserJavascriptExecInput</a>
- <a href="https://pkg.go.dev/github.com/anthropics/anthropic-sdk-go/v2">anthropic</a>.<a href="https://pkg.go.dev/github.com/anthropics/anthropic-sdk-go/v2#BrowserJavascriptExecToolUseBlock">BrowserJavascriptExecToolUseBlock</a>
- <a href="https://pkg.go.dev/github.com/anthropics/anthropic-sdk-go/v2">anthropic</a>.<a href="https://pkg.go.dev/github.com/anthropics/anthropic-sdk-go/v2#BrowserKeyInput">BrowserKeyInput</a>
- <a href="https://pkg.go.dev/github.com/anthropics/anthropic-sdk-go/v2">anthropic</a>.<a href="https://pkg.go.dev/github.com/anthropics/anthropic-sdk-go/v2#BrowserKeyToolUseBlock">BrowserKeyToolUseBlock</a>
- <a href="https://pkg.go.dev/github.com/anthropics/anthropic-sdk-go/v2">anthropic</a>.<a href="https://pkg.go.dev/github.com/anthropics/anthropic-sdk-go/v2#BrowserLeftClickDragInput">BrowserLeftClickDragInput</a>
- <a href="https://pkg.go.dev/github.com/anthropics/anthropic-sdk-go/v2">anthropic</a>.<a href="https://pkg.go.dev/github.com/anthropics/anthropic-sdk-go/v2#BrowserLeftClickDragToolUseBlock">BrowserLeftClickDragToolUseBlock</a>
- <a href="https://pkg.go.dev/github.com/anthropics/anthropic-sdk-go/v2">anthropic</a>.<a href="https://pkg.go.dev/github.com/anthropics/anthropic-sdk-go/v2#BrowserLeftClickInput">BrowserLeftClickInput</a>
- <a href="https://pkg.go.dev/github.com/anthropics/anthropic-sdk-go/v2">anthropic</a>.<a href="https://pkg.go.dev/github.com/anthropics/anthropic-sdk-go/v2#BrowserLeftClickToolUseBlock">BrowserLeftClickToolUseBlock</a>
- <a href="https://pkg.go.dev/github.com/anthropics/anthropic-sdk-go/v2">anthropic</a>.<a href="https://pkg.go.dev/github.com/anthropics/anthropic-sdk-go/v2#BrowserLeftMouseDownInput">BrowserLeftMouseDownInput</a>
- <a href="https://pkg.go.dev/github.com/anthropics/anthropic-sdk-go/v2">anthropic</a>.<a href="https://pkg.go.dev/github.com/anthropics/anthropic-sdk-go/v2#BrowserLeftMouseDownToolUseBlock">BrowserLeftMouseDownToolUseBlock</a>
- <a href="https://pkg.go.dev/github.com/anthropics/anthropic-sdk-go/v2">anthropic</a>.<a href="https://pkg.go.dev/github.com/anthropics/anthropic-sdk-go/v2#BrowserLeftMouseUpInput">BrowserLeftMouseUpInput</a>
- <a href="https://pkg.go.dev/github.com/anthropics/anthropic-sdk-go/v2">anthropic</a>.<a href="https://pkg.go.dev/github.com/anthropics/anthropic-sdk-go/v2#BrowserLeftMouseUpToolUseBlock">BrowserLeftMouseUpToolUseBlock</a>
- <a href="https://pkg.go.dev/github.com/anthropics/anthropic-sdk-go/v2">anthropic</a>.<a href="https://pkg.go.dev/github.com/anthropics/anthropic-sdk-go/v2#BrowserListTabsInput">BrowserListTabsInput</a>
- <a href="https://pkg.go.dev/github.com/anthropics/anthropic-sdk-go/v2">anthropic</a>.<a href="https://pkg.go.dev/github.com/anthropics/anthropic-sdk-go/v2#BrowserListTabsToolUseBlock">BrowserListTabsToolUseBlock</a>
- <a href="https://pkg.go.dev/github.com/anthropics/anthropic-sdk-go/v2">anthropic</a>.<a href="https://pkg.go.dev/github.com/anthropics/anthropic-sdk-go/v2#BrowserMiddleClickInput">BrowserMiddleClickInput</a>
- <a href="https://pkg.go.dev/github.com/anthropics/anthropic-sdk-go/v2">anthropic</a>.<a href="https://pkg.go.dev/github.com/anthropics/anthropic-sdk-go/v2#BrowserMiddleClickToolUseBlock">BrowserMiddleClickToolUseBlock</a>
- <a href="https://pkg.go.dev/github.com/anthropics/anthropic-sdk-go/v2">anthropic</a>.<a href="https://pkg.go.dev/github.com/anthropics/anthropic-sdk-go/v2#BrowserMouseMoveInput">BrowserMouseMoveInput</a>
- <a href="https://pkg.go.dev/github.com/anthropics/anthropic-sdk-go/v2">anthropic</a>.<a href="https://pkg.go.dev/github.com/anthropics/anthropic-sdk-go/v2#BrowserMouseMoveToolUseBlock">BrowserMouseMoveToolUseBlock</a>
- <a href="https://pkg.go.dev/github.com/anthropics/anthropic-sdk-go/v2">anthropic</a>.<a href="https://pkg.go.dev/github.com/anthropics/anthropic-sdk-go/v2#BrowserNavigateInput">BrowserNavigateInput</a>
- <a href="https://pkg.go.dev/github.com/anthropics/anthropic-sdk-go/v2">anthropic</a>.<a href="https://pkg.go.dev/github.com/anthropics/anthropic-sdk-go/v2#BrowserNavigateToolUseBlock">BrowserNavigateToolUseBlock</a>
- <a href="https://pkg.go.dev/github.com/anthropics/anthropic-sdk-go/v2">anthropic</a>.<a href="https://pkg.go.dev/github.com/anthropics/anthropic-sdk-go/v2#BrowserNewTabInput">BrowserNewTabInput</a>
- <a href="https://pkg.go.dev/github.com/anthropics/anthropic-sdk-go/v2">anthropic</a>.<a href="https://pkg.go.dev/github.com/anthropics/anthropic-sdk-go/v2#BrowserNewTabToolUseBlock">BrowserNewTabToolUseBlock</a>
- <a href="https://pkg.go.dev/github.com/anthropics/anthropic-sdk-go/v2">anthropic</a>.<a href="https://pkg.go.dev/github.com/anthropics/anthropic-sdk-go/v2#BrowserReadConsoleInput">BrowserReadConsoleInput</a>
- <a href="https://pkg.go.dev/github.com/anthropics/anthropic-sdk-go/v2">anthropic</a>.<a href="https://pkg.go.dev/github.com/anthropics/anthropic-sdk-go/v2#BrowserReadConsoleToolUseBlock">BrowserReadConsoleToolUseBlock</a>
- <a href="https://pkg.go.dev/github.com/anthropics/anthropic-sdk-go/v2">anthropic</a>.<a href="https://pkg.go.dev/github.com/anthropics/anthropic-sdk-go/v2#BrowserReadNetworkInput">BrowserReadNetworkInput</a>
- <a href="https://pkg.go.dev/github.com/anthropics/anthropic-sdk-go/v2">anthropic</a>.<a href="https://pkg.go.dev/github.com/anthropics/anthropic-sdk-go/v2#BrowserReadNetworkToolUseBlock">BrowserReadNetworkToolUseBlock</a>
- <a href="https://pkg.go.dev/github.com/anthropics/anthropic-sdk-go/v2">anthropic</a>.<a href="https://pkg.go.dev/github.com/anthropics/anthropic-sdk-go/v2#BrowserReadPageFilter">BrowserReadPageFilter</a>
- <a href="https://pkg.go.dev/github.com/anthropics/anthropic-sdk-go/v2">anthropic</a>.<a href="https://pkg.go.dev/github.com/anthropics/anthropic-sdk-go/v2#BrowserReadPageInput">BrowserReadPageInput</a>
- <a href="https://pkg.go.dev/github.com/anthropics/anthropic-sdk-go/v2">anthropic</a>.<a href="https://pkg.go.dev/github.com/anthropics/anthropic-sdk-go/v2#BrowserReadPageToolUseBlock">BrowserReadPageToolUseBlock</a>
- <a href="https://pkg.go.dev/github.com/anthropics/anthropic-sdk-go/v2">anthropic</a>.<a href="https://pkg.go.dev/github.com/anthropics/anthropic-sdk-go/v2#BrowserRefTarget">BrowserRefTarget</a>
- <a href="https://pkg.go.dev/github.com/anthropics/anthropic-sdk-go/v2">anthropic</a>.<a href="https://pkg.go.dev/github.com/anthropics/anthropic-sdk-go/v2#BrowserRightClickInput">BrowserRightClickInput</a>
- <a href="https://pkg.go.dev/github.com/anthropics/anthropic-sdk-go/v2">anthropic</a>.<a href="https://pkg.go.dev/github.com/anthropics/anthropic-sdk-go/v2#BrowserRightClickToolUseBlock">BrowserRightClickToolUseBlock</a>
- <a href="https://pkg.go.dev/github.com/anthropics/anthropic-sdk-go/v2">anthropic</a>.<a href="https://pkg.go.dev/github.com/anthropics/anthropic-sdk-go/v2#BrowserScreenshotInput">BrowserScreenshotInput</a>
- <a href="https://pkg.go.dev/github.com/anthropics/anthropic-sdk-go/v2">anthropic</a>.<a href="https://pkg.go.dev/github.com/anthropics/anthropic-sdk-go/v2#BrowserScreenshotToolUseBlock">BrowserScreenshotToolUseBlock</a>
- <a href="https://pkg.go.dev/github.com/anthropics/anthropic-sdk-go/v2">anthropic</a>.<a href="https://pkg.go.dev/github.com/anthropics/anthropic-sdk-go/v2#BrowserScrollDirection">BrowserScrollDirection</a>
- <a href="https://pkg.go.dev/github.com/anthropics/anthropic-sdk-go/v2">anthropic</a>.<a href="https://pkg.go.dev/github.com/anthropics/anthropic-sdk-go/v2#BrowserScrollInput">BrowserScrollInput</a>
- <a href="https://pkg.go.dev/github.com/anthropics/anthropic-sdk-go/v2">anthropic</a>.<a href="https://pkg.go.dev/github.com/anthropics/anthropic-sdk-go/v2#BrowserScrollToInput">BrowserScrollToInput</a>
- <a href="https://pkg.go.dev/github.com/anthropics/anthropic-sdk-go/v2">anthropic</a>.<a href="https://pkg.go.dev/github.com/anthropics/anthropic-sdk-go/v2#BrowserScrollToToolUseBlock">BrowserScrollToToolUseBlock</a>
- <a href="https://pkg.go.dev/github.com/anthropics/anthropic-sdk-go/v2">anthropic</a>.<a href="https://pkg.go.dev/github.com/anthropics/anthropic-sdk-go/v2#BrowserScrollToolUseBlock">BrowserScrollToolUseBlock</a>
- <a href="https://pkg.go.dev/github.com/anthropics/anthropic-sdk-go/v2">anthropic</a>.<a href="https://pkg.go.dev/github.com/anthropics/anthropic-sdk-go/v2#BrowserSwitchTabInput">BrowserSwitchTabInput</a>
- <a href="https://pkg.go.dev/github.com/anthropics/anthropic-sdk-go/v2">anthropic</a>.<a href="https://pkg.go.dev/github.com/anthropics/anthropic-sdk-go/v2#BrowserSwitchTabToolUseBlock">BrowserSwitchTabToolUseBlock</a>
- <a href="https://pkg.go.dev/github.com/anthropics/anthropic-sdk-go/v2">anthropic</a>.<a href="https://pkg.go.dev/github.com/anthropics/anthropic-sdk-go/v2#BrowserToolUseBlockUnion">BrowserToolUseBlockUnion</a>
- <a href="https://pkg.go.dev/github.com/anthropics/anthropic-sdk-go/v2">anthropic</a>.<a href="https://pkg.go.dev/github.com/anthropics/anthropic-sdk-go/v2#BrowserTripleClickInput">BrowserTripleClickInput</a>
- <a href="https://pkg.go.dev/github.com/anthropics/anthropic-sdk-go/v2">anthropic</a>.<a href="https://pkg.go.dev/github.com/anthropics/anthropic-sdk-go/v2#BrowserTripleClickToolUseBlock">BrowserTripleClickToolUseBlock</a>
- <a href="https://pkg.go.dev/github.com/anthropics/anthropic-sdk-go/v2">anthropic</a>.<a href="https://pkg.go.dev/github.com/anthropics/anthropic-sdk-go/v2#BrowserTypeInput">BrowserTypeInput</a>
- <a href="https://pkg.go.dev/github.com/anthropics/anthropic-sdk-go/v2">anthropic</a>.<a href="https://pkg.go.dev/github.com/anthropics/anthropic-sdk-go/v2#BrowserTypeToolUseBlock">BrowserTypeToolUseBlock</a>
- <a href="https://pkg.go.dev/github.com/anthropics/anthropic-sdk-go/v2">anthropic</a>.<a href="https://pkg.go.dev/github.com/anthropics/anthropic-sdk-go/v2#BrowserWaitInput">BrowserWaitInput</a>
- <a href="https://pkg.go.dev/github.com/anthropics/anthropic-sdk-go/v2">anthropic</a>.<a href="https://pkg.go.dev/github.com/anthropics/anthropic-sdk-go/v2#BrowserWaitToolUseBlock">BrowserWaitToolUseBlock</a>
- <a href="https://pkg.go.dev/github.com/anthropics/anthropic-sdk-go/v2">anthropic</a>.<a href="https://pkg.go.dev/github.com/anthropics/anthropic-sdk-go/v2#BrowserZoomInput">BrowserZoomInput</a>
- <a href="https://pkg.go.dev/github.com/anthropics/anthropic-sdk-go/v2">anthropic</a>.<a href="https://pkg.go.dev/github.com/anthropics/anthropic-sdk-go/v2#BrowserZoomToolUseBlock">BrowserZoomToolUseBlock</a>
- <a href="https://pkg.go.dev/github.com/anthropics/anthropic-sdk-go/v2">anthropic</a>.<a href="https://pkg.go.dev/github.com/anthropics/anthropic-sdk-go/v2#CacheCreation">CacheCreation</a>
- <a href="https://pkg.go.dev/github.com/anthropics/anthropic-sdk-go/v2">anthropic</a>.<a href="https://pkg.go.dev/github.com/anthropics/anthropic-sdk-go/v2#CacheMissMessagesChanged">CacheMissMessagesChanged</a>
- <a href="https://pkg.go.dev/github.com/anthropics/anthropic-sdk-go/v2">anthropic</a>.<a href="https://pkg.go.dev/github.com/anthropics/anthropic-sdk-go/v2#CacheMissModelChanged">CacheMissModelChanged</a>
- <a href="https://pkg.go.dev/github.com/anthropics/anthropic-sdk-go/v2">anthropic</a>.<a href="https://pkg.go.dev/github.com/anthropics/anthropic-sdk-go/v2#CacheMissPreviousMessageNotFound">CacheMissPreviousMessageNotFound</a>
- <a href="https://pkg.go.dev/github.com/anthropics/anthropic-sdk-go/v2">anthropic</a>.<a href="https://pkg.go.dev/github.com/anthropics/anthropic-sdk-go/v2#CacheMissReasonUnion">CacheMissReasonUnion</a>
- <a href="https://pkg.go.dev/github.com/anthropics/anthropic-sdk-go/v2">anthropic</a>.<a href="https://pkg.go.dev/github.com/anthropics/anthropic-sdk-go/v2#CacheMissSystemChanged">CacheMissSystemChanged</a>
- <a href="https://pkg.go.dev/github.com/anthropics/anthropic-sdk-go/v2">anthropic</a>.<a href="https://pkg.go.dev/github.com/anthropics/anthropic-sdk-go/v2#CacheMissToolsChanged">CacheMissToolsChanged</a>
- <a href="https://pkg.go.dev/github.com/anthropics/anthropic-sdk-go/v2">anthropic</a>.<a href="https://pkg.go.dev/github.com/anthropics/anthropic-sdk-go/v2#CacheMissUnavailable">CacheMissUnavailable</a>
- <a href="https://pkg.go.dev/github.com/anthropics/anthropic-sdk-go/v2">anthropic</a>.<a href="https://pkg.go.dev/github.com/anthropics/anthropic-sdk-go/v2#CitationCharLocation">CitationCharLocation</a>
- <a href="https://pkg.go.dev/github.com/anthropics/anthropic-sdk-go/v2">anthropic</a>.<a href="https://pkg.go.dev/github.com/anthropics/anthropic-sdk-go/v2#CitationContentBlockLocation">CitationContentBlockLocation</a>
- <a href="https://pkg.go.dev/github.com/anthropics/anthropic-sdk-go/v2">anthropic</a>.<a href="https://pkg.go.dev/github.com/anthropics/anthropic-sdk-go/v2#CitationPageLocation">CitationPageLocation</a>
- <a href="https://pkg.go.dev/github.com/anthropics/anthropic-sdk-go/v2">anthropic</a>.<a href="https://pkg.go.dev/github.com/anthropics/anthropic-sdk-go/v2#CitationsConfig">CitationsConfig</a>
- <a href="https://pkg.go.dev/github.com/anthropics/anthropic-sdk-go/v2">anthropic</a>.<a href="https://pkg.go.dev/github.com/anthropics/anthropic-sdk-go/v2#CitationsDelta">CitationsDelta</a>
- <a href="https://pkg.go.dev/github.com/anthropics/anthropic-sdk-go/v2">anthropic</a>.<a href="https://pkg.go.dev/github.com/anthropics/anthropic-sdk-go/v2#CitationsSearchResultLocation">CitationsSearchResultLocation</a>
- <a href="https://pkg.go.dev/github.com/anthropics/anthropic-sdk-go/v2">anthropic</a>.<a href="https://pkg.go.dev/github.com/anthropics/anthropic-sdk-go/v2#CitationsWebSearchResultLocation">CitationsWebSearchResultLocation</a>
- <a href="https://pkg.go.dev/github.com/anthropics/anthropic-sdk-go/v2">anthropic</a>.<a href="https://pkg.go.dev/github.com/anthropics/anthropic-sdk-go/v2#CodeExecutionOutputBlock">CodeExecutionOutputBlock</a>
- <a href="https://pkg.go.dev/github.com/anthropics/anthropic-sdk-go/v2">anthropic</a>.<a href="https://pkg.go.dev/github.com/anthropics/anthropic-sdk-go/v2#CodeExecutionResultBlock">CodeExecutionResultBlock</a>
- <a href="https://pkg.go.dev/github.com/anthropics/anthropic-sdk-go/v2">anthropic</a>.<a href="https://pkg.go.dev/github.com/anthropics/anthropic-sdk-go/v2#CodeExecutionToolResultBlock">CodeExecutionToolResultBlock</a>
- <a href="https://pkg.go.dev/github.com/anthropics/anthropic-sdk-go/v2">anthropic</a>.<a href="https://pkg.go.dev/github.com/anthropics/anthropic-sdk-go/v2#CodeExecutionToolResultBlockContentUnion">CodeExecutionToolResultBlockContentUnion</a>
- <a href="https://pkg.go.dev/github.com/anthropics/anthropic-sdk-go/v2">anthropic</a>.<a href="https://pkg.go.dev/github.com/anthropics/anthropic-sdk-go/v2#CodeExecutionToolResultErrorCode">CodeExecutionToolResultErrorCode</a>
- <a href="https://pkg.go.dev/github.com/anthropics/anthropic-sdk-go/v2">anthropic</a>.<a href="https://pkg.go.dev/github.com/anthropics/anthropic-sdk-go/v2#CodeExecutionToolResultErrorObject">CodeExecutionToolResultErrorObject</a>
- <a href="https://pkg.go.dev/github.com/anthropics/anthropic-sdk-go/v2">anthropic</a>.<a href="https://pkg.go.dev/github.com/anthropics/anthropic-sdk-go/v2#CompactionBlockAmbiguousErrorDetails">CompactionBlockAmbiguousErrorDetails</a>
- <a href="https://pkg.go.dev/github.com/anthropics/anthropic-sdk-go/v2">anthropic</a>.<a href="https://pkg.go.dev/github.com/anthropics/anthropic-sdk-go/v2#CompactionBlockMisplacedErrorDetails">CompactionBlockMisplacedErrorDetails</a>
- <a href="https://pkg.go.dev/github.com/anthropics/anthropic-sdk-go/v2">anthropic</a>.<a href="https://pkg.go.dev/github.com/anthropics/anthropic-sdk-go/v2#CompactionContentMismatchErrorDetails">CompactionContentMismatchErrorDetails</a>
- <a href="https://pkg.go.dev/github.com/anthropics/anthropic-sdk-go/v2">anthropic</a>.<a href="https://pkg.go.dev/github.com/anthropics/anthropic-sdk-go/v2#CompactionIncompleteTurnErrorDetails">CompactionIncompleteTurnErrorDetails</a>
- <a href="https://pkg.go.dev/github.com/anthropics/anthropic-sdk-go/v2">anthropic</a>.<a href="https://pkg.go.dev/github.com/anthropics/anthropic-sdk-go/v2#CompactionNothingToSummarizeErrorDetails">CompactionNothingToSummarizeErrorDetails</a>
- <a href="https://pkg.go.dev/github.com/anthropics/anthropic-sdk-go/v2">anthropic</a>.<a href="https://pkg.go.dev/github.com/anthropics/anthropic-sdk-go/v2#CompactionSignatureInvalidErrorDetails">CompactionSignatureInvalidErrorDetails</a>
- <a href="https://pkg.go.dev/github.com/anthropics/anthropic-sdk-go/v2">anthropic</a>.<a href="https://pkg.go.dev/github.com/anthropics/anthropic-sdk-go/v2#CompactionTooManyToolReferencesErrorDetails">CompactionTooManyToolReferencesErrorDetails</a>
- <a href="https://pkg.go.dev/github.com/anthropics/anthropic-sdk-go/v2">anthropic</a>.<a href="https://pkg.go.dev/github.com/anthropics/anthropic-sdk-go/v2#CompactionToolChangesMismatchErrorDetails">CompactionToolChangesMismatchErrorDetails</a>
- <a href="https://pkg.go.dev/github.com/anthropics/anthropic-sdk-go/v2">anthropic</a>.<a href="https://pkg.go.dev/github.com/anthropics/anthropic-sdk-go/v2#CompactionUnavailableErrorDetails">CompactionUnavailableErrorDetails</a>
- <a href="https://pkg.go.dev/github.com/anthropics/anthropic-sdk-go/v2">anthropic</a>.<a href="https://pkg.go.dev/github.com/anthropics/anthropic-sdk-go/v2#ComputerCursorPositionInput">ComputerCursorPositionInput</a>
- <a href="https://pkg.go.dev/github.com/anthropics/anthropic-sdk-go/v2">anthropic</a>.<a href="https://pkg.go.dev/github.com/anthropics/anthropic-sdk-go/v2#ComputerCursorPositionToolUseBlock">ComputerCursorPositionToolUseBlock</a>
- <a href="https://pkg.go.dev/github.com/anthropics/anthropic-sdk-go/v2">anthropic</a>.<a href="https://pkg.go.dev/github.com/anthropics/anthropic-sdk-go/v2#ComputerDoubleClickInput">ComputerDoubleClickInput</a>
- <a href="https://pkg.go.dev/github.com/anthropics/anthropic-sdk-go/v2">anthropic</a>.<a href="https://pkg.go.dev/github.com/anthropics/anthropic-sdk-go/v2#ComputerDoubleClickToolUseBlock">ComputerDoubleClickToolUseBlock</a>
- <a href="https://pkg.go.dev/github.com/anthropics/anthropic-sdk-go/v2">anthropic</a>.<a href="https://pkg.go.dev/github.com/anthropics/anthropic-sdk-go/v2#ComputerHoldKeyInput">ComputerHoldKeyInput</a>
- <a href="https://pkg.go.dev/github.com/anthropics/anthropic-sdk-go/v2">anthropic</a>.<a href="https://pkg.go.dev/github.com/anthropics/anthropic-sdk-go/v2#ComputerHoldKeyToolUseBlock">ComputerHoldKeyToolUseBlock</a>
- <a href="https://pkg.go.dev/github.com/anthropics/anthropic-sdk-go/v2">anthropic</a>.<a href="https://pkg.go.dev/github.com/anthropics/anthropic-sdk-go/v2#ComputerKeyInput">ComputerKeyInput</a>
- <a href="https://pkg.go.dev/github.com/anthropics/anthropic-sdk-go/v2">anthropic</a>.<a href="https://pkg.go.dev/github.com/anthropics/anthropic-sdk-go/v2#ComputerKeyToolUseBlock">ComputerKeyToolUseBlock</a>
- <a href="https://pkg.go.dev/github.com/anthropics/anthropic-sdk-go/v2">anthropic</a>.<a href="https://pkg.go.dev/github.com/anthropics/anthropic-sdk-go/v2#ComputerLeftClickDragInput">ComputerLeftClickDragInput</a>
- <a href="https://pkg.go.dev/github.com/anthropics/anthropic-sdk-go/v2">anthropic</a>.<a href="https://pkg.go.dev/github.com/anthropics/anthropic-sdk-go/v2#ComputerLeftClickDragToolUseBlock">ComputerLeftClickDragToolUseBlock</a>
- <a href="https://pkg.go.dev/github.com/anthropics/anthropic-sdk-go/v2">anthropic</a>.<a href="https://pkg.go.dev/github.com/anthropics/anthropic-sdk-go/v2#ComputerLeftClickInput">ComputerLeftClickInput</a>
- <a href="https://pkg.go.dev/github.com/anthropics/anthropic-sdk-go/v2">anthropic</a>.<a href="https://pkg.go.dev/github.com/anthropics/anthropic-sdk-go/v2#ComputerLeftClickToolUseBlock">ComputerLeftClickToolUseBlock</a>
- <a href="https://pkg.go.dev/github.com/anthropics/anthropic-sdk-go/v2">anthropic</a>.<a href="https://pkg.go.dev/github.com/anthropics/anthropic-sdk-go/v2#ComputerLeftMouseDownInput">ComputerLeftMouseDownInput</a>
- <a href="https://pkg.go.dev/github.com/anthropics/anthropic-sdk-go/v2">anthropic</a>.<a href="https://pkg.go.dev/github.com/anthropics/anthropic-sdk-go/v2#ComputerLeftMouseDownToolUseBlock">ComputerLeftMouseDownToolUseBlock</a>
- <a href="https://pkg.go.dev/github.com/anthropics/anthropic-sdk-go/v2">anthropic</a>.<a href="https://pkg.go.dev/github.com/anthropics/anthropic-sdk-go/v2#ComputerLeftMouseUpInput">ComputerLeftMouseUpInput</a>
- <a href="https://pkg.go.dev/github.com/anthropics/anthropic-sdk-go/v2">anthropic</a>.<a href="https://pkg.go.dev/github.com/anthropics/anthropic-sdk-go/v2#ComputerLeftMouseUpToolUseBlock">ComputerLeftMouseUpToolUseBlock</a>
- <a href="https://pkg.go.dev/github.com/anthropics/anthropic-sdk-go/v2">anthropic</a>.<a href="https://pkg.go.dev/github.com/anthropics/anthropic-sdk-go/v2#ComputerMiddleClickInput">ComputerMiddleClickInput</a>
- <a href="https://pkg.go.dev/github.com/anthropics/anthropic-sdk-go/v2">anthropic</a>.<a href="https://pkg.go.dev/github.com/anthropics/anthropic-sdk-go/v2#ComputerMiddleClickToolUseBlock">ComputerMiddleClickToolUseBlock</a>
- <a href="https://pkg.go.dev/github.com/anthropics/anthropic-sdk-go/v2">anthropic</a>.<a href="https://pkg.go.dev/github.com/anthropics/anthropic-sdk-go/v2#ComputerMouseMoveInput">ComputerMouseMoveInput</a>
- <a href="https://pkg.go.dev/github.com/anthropics/anthropic-sdk-go/v2">anthropic</a>.<a href="https://pkg.go.dev/github.com/anthropics/anthropic-sdk-go/v2#ComputerMouseMoveToolUseBlock">ComputerMouseMoveToolUseBlock</a>
- <a href="https://pkg.go.dev/github.com/anthropics/anthropic-sdk-go/v2">anthropic</a>.<a href="https://pkg.go.dev/github.com/anthropics/anthropic-sdk-go/v2#ComputerRightClickInput">ComputerRightClickInput</a>
- <a href="https://pkg.go.dev/github.com/anthropics/anthropic-sdk-go/v2">anthropic</a>.<a href="https://pkg.go.dev/github.com/anthropics/anthropic-sdk-go/v2#ComputerRightClickToolUseBlock">ComputerRightClickToolUseBlock</a>
- <a href="https://pkg.go.dev/github.com/anthropics/anthropic-sdk-go/v2">anthropic</a>.<a href="https://pkg.go.dev/github.com/anthropics/anthropic-sdk-go/v2#ComputerScreenshotInput">ComputerScreenshotInput</a>
- <a href="https://pkg.go.dev/github.com/anthropics/anthropic-sdk-go/v2">anthropic</a>.<a href="https://pkg.go.dev/github.com/anthropics/anthropic-sdk-go/v2#ComputerScreenshotToolUseBlock">ComputerScreenshotToolUseBlock</a>
- <a href="https://pkg.go.dev/github.com/anthropics/anthropic-sdk-go/v2">anthropic</a>.<a href="https://pkg.go.dev/github.com/anthropics/anthropic-sdk-go/v2#ComputerScrollDirection">ComputerScrollDirection</a>
- <a href="https://pkg.go.dev/github.com/anthropics/anthropic-sdk-go/v2">anthropic</a>.<a href="https://pkg.go.dev/github.com/anthropics/anthropic-sdk-go/v2#ComputerScrollInput">ComputerScrollInput</a>
- <a href="https://pkg.go.dev/github.com/anthropics/anthropic-sdk-go/v2">anthropic</a>.<a href="https://pkg.go.dev/github.com/anthropics/anthropic-sdk-go/v2#ComputerScrollToolUseBlock">ComputerScrollToolUseBlock</a>
- <a href="https://pkg.go.dev/github.com/anthropics/anthropic-sdk-go/v2">anthropic</a>.<a href="https://pkg.go.dev/github.com/anthropics/anthropic-sdk-go/v2#ComputerToolUseBlockUnion">ComputerToolUseBlockUnion</a>
- <a href="https://pkg.go.dev/github.com/anthropics/anthropic-sdk-go/v2">anthropic</a>.<a href="https://pkg.go.dev/github.com/anthropics/anthropic-sdk-go/v2#ComputerTripleClickInput">ComputerTripleClickInput</a>
- <a href="https://pkg.go.dev/github.com/anthropics/anthropic-sdk-go/v2">anthropic</a>.<a href="https://pkg.go.dev/github.com/anthropics/anthropic-sdk-go/v2#ComputerTripleClickToolUseBlock">ComputerTripleClickToolUseBlock</a>
- <a href="https://pkg.go.dev/github.com/anthropics/anthropic-sdk-go/v2">anthropic</a>.<a href="https://pkg.go.dev/github.com/anthropics/anthropic-sdk-go/v2#ComputerTypeInput">ComputerTypeInput</a>
- <a href="https://pkg.go.dev/github.com/anthropics/anthropic-sdk-go/v2">anthropic</a>.<a href="https://pkg.go.dev/github.com/anthropics/anthropic-sdk-go/v2#ComputerTypeToolUseBlock">ComputerTypeToolUseBlock</a>
- <a href="https://pkg.go.dev/github.com/anthropics/anthropic-sdk-go/v2">anthropic</a>.<a href="https://pkg.go.dev/github.com/anthropics/anthropic-sdk-go/v2#ComputerWaitInput">ComputerWaitInput</a>
- <a href="https://pkg.go.dev/github.com/anthropics/anthropic-sdk-go/v2">anthropic</a>.<a href="https://pkg.go.dev/github.com/anthropics/anthropic-sdk-go/v2#ComputerWaitToolUseBlock">ComputerWaitToolUseBlock</a>
- <a href="https://pkg.go.dev/github.com/anthropics/anthropic-sdk-go/v2">anthropic</a>.<a href="https://pkg.go.dev/github.com/anthropics/anthropic-sdk-go/v2#ComputerZoomInput">ComputerZoomInput</a>
- <a href="https://pkg.go.dev/github.com/anthropics/anthropic-sdk-go/v2">anthropic</a>.<a href="https://pkg.go.dev/github.com/anthropics/anthropic-sdk-go/v2#ComputerZoomToolUseBlock">ComputerZoomToolUseBlock</a>
- <a href="https://pkg.go.dev/github.com/anthropics/anthropic-sdk-go/v2">anthropic</a>.<a href="https://pkg.go.dev/github.com/anthropics/anthropic-sdk-go/v2#Container">Container</a>
- <a href="https://pkg.go.dev/github.com/anthropics/anthropic-sdk-go/v2">anthropic</a>.<a href="https://pkg.go.dev/github.com/anthropics/anthropic-sdk-go/v2#ContainerSkill">ContainerSkill</a>
- <a href="https://pkg.go.dev/github.com/anthropics/anthropic-sdk-go/v2">anthropic</a>.<a href="https://pkg.go.dev/github.com/anthropics/anthropic-sdk-go/v2#ContainerUploadBlock">ContainerUploadBlock</a>
- <a href="https://pkg.go.dev/github.com/anthropics/anthropic-sdk-go/v2">anthropic</a>.<a href="https://pkg.go.dev/github.com/anthropics/anthropic-sdk-go/v2#ContentBlockUnion">ContentBlockUnion</a>
- <a href="https://pkg.go.dev/github.com/anthropics/anthropic-sdk-go/v2">anthropic</a>.<a href="https://pkg.go.dev/github.com/anthropics/anthropic-sdk-go/v2#Diagnostics">Diagnostics</a>
- <a href="https://pkg.go.dev/github.com/anthropics/anthropic-sdk-go/v2">anthropic</a>.<a href="https://pkg.go.dev/github.com/anthropics/anthropic-sdk-go/v2#DirectCaller">DirectCaller</a>
- <a href="https://pkg.go.dev/github.com/anthropics/anthropic-sdk-go/v2">anthropic</a>.<a href="https://pkg.go.dev/github.com/anthropics/anthropic-sdk-go/v2#DocumentBlock">DocumentBlock</a>
- <a href="https://pkg.go.dev/github.com/anthropics/anthropic-sdk-go/v2">anthropic</a>.<a href="https://pkg.go.dev/github.com/anthropics/anthropic-sdk-go/v2#DocumentTextLimitExceededErrorDetails">DocumentTextLimitExceededErrorDetails</a>
- <a href="https://pkg.go.dev/github.com/anthropics/anthropic-sdk-go/v2">anthropic</a>.<a href="https://pkg.go.dev/github.com/anthropics/anthropic-sdk-go/v2#EncryptedCodeExecutionResultBlock">EncryptedCodeExecutionResultBlock</a>
- <a href="https://pkg.go.dev/github.com/anthropics/anthropic-sdk-go/v2">anthropic</a>.<a href="https://pkg.go.dev/github.com/anthropics/anthropic-sdk-go/v2#ImageDimensionsTooLargeErrorDetails">ImageDimensionsTooLargeErrorDetails</a>
- <a href="https://pkg.go.dev/github.com/anthropics/anthropic-sdk-go/v2">anthropic</a>.<a href="https://pkg.go.dev/github.com/anthropics/anthropic-sdk-go/v2#InputJSONDelta">InputJSONDelta</a>
- <a href="https://pkg.go.dev/github.com/anthropics/anthropic-sdk-go/v2">anthropic</a>.<a href="https://pkg.go.dev/github.com/anthropics/anthropic-sdk-go/v2#MediaDownloadFailedErrorDetails">MediaDownloadFailedErrorDetails</a>
- <a href="https://pkg.go.dev/github.com/anthropics/anthropic-sdk-go/v2">anthropic</a>.<a href="https://pkg.go.dev/github.com/anthropics/anthropic-sdk-go/v2#MediaProcessingFailedErrorDetails">MediaProcessingFailedErrorDetails</a>
- <a href="https://pkg.go.dev/github.com/anthropics/anthropic-sdk-go/v2">anthropic</a>.<a href="https://pkg.go.dev/github.com/anthropics/anthropic-sdk-go/v2#Message">Message</a>
- <a href="https://pkg.go.dev/github.com/anthropics/anthropic-sdk-go/v2">anthropic</a>.<a href="https://pkg.go.dev/github.com/anthropics/anthropic-sdk-go/v2#MessageDeltaUsage">MessageDeltaUsage</a>
- <a href="https://pkg.go.dev/github.com/anthropics/anthropic-sdk-go/v2">anthropic</a>.<a href="https://pkg.go.dev/github.com/anthropics/anthropic-sdk-go/v2#MessageTokensCount">MessageTokensCount</a>
- <a href="https://pkg.go.dev/github.com/anthropics/anthropic-sdk-go/v2">anthropic</a>.<a href="https://pkg.go.dev/github.com/anthropics/anthropic-sdk-go/v2#Model">Model</a>
- <a href="https://pkg.go.dev/github.com/anthropics/anthropic-sdk-go/v2">anthropic</a>.<a href="https://pkg.go.dev/github.com/anthropics/anthropic-sdk-go/v2#OutputTokensDetails">OutputTokensDetails</a>
- <a href="https://pkg.go.dev/github.com/anthropics/anthropic-sdk-go/v2">anthropic</a>.<a href="https://pkg.go.dev/github.com/anthropics/anthropic-sdk-go/v2#PlainTextSource">PlainTextSource</a>
- <a href="https://pkg.go.dev/github.com/anthropics/anthropic-sdk-go/v2">anthropic</a>.<a href="https://pkg.go.dev/github.com/anthropics/anthropic-sdk-go/v2#RawContentBlockDeltaUnion">RawContentBlockDeltaUnion</a>
- <a href="https://pkg.go.dev/github.com/anthropics/anthropic-sdk-go/v2">anthropic</a>.<a href="https://pkg.go.dev/github.com/anthropics/anthropic-sdk-go/v2#ContentBlockDeltaEvent">ContentBlockDeltaEvent</a>
- <a href="https://pkg.go.dev/github.com/anthropics/anthropic-sdk-go/v2">anthropic</a>.<a href="https://pkg.go.dev/github.com/anthropics/anthropic-sdk-go/v2#ContentBlockStartEvent">ContentBlockStartEvent</a>
- <a href="https://pkg.go.dev/github.com/anthropics/anthropic-sdk-go/v2">anthropic</a>.<a href="https://pkg.go.dev/github.com/anthropics/anthropic-sdk-go/v2#ContentBlockStopEvent">ContentBlockStopEvent</a>
- <a href="https://pkg.go.dev/github.com/anthropics/anthropic-sdk-go/v2">anthropic</a>.<a href="https://pkg.go.dev/github.com/anthropics/anthropic-sdk-go/v2#MessageDeltaEvent">MessageDeltaEvent</a>
- <a href="https://pkg.go.dev/github.com/anthropics/anthropic-sdk-go/v2">anthropic</a>.<a href="https://pkg.go.dev/github.com/anthropics/anthropic-sdk-go/v2#MessageStartEvent">MessageStartEvent</a>
- <a href="https://pkg.go.dev/github.com/anthropics/anthropic-sdk-go/v2">anthropic</a>.<a href="https://pkg.go.dev/github.com/anthropics/anthropic-sdk-go/v2#MessageStopEvent">MessageStopEvent</a>
- <a href="https://pkg.go.dev/github.com/anthropics/anthropic-sdk-go/v2">anthropic</a>.<a href="https://pkg.go.dev/github.com/anthropics/anthropic-sdk-go/v2#MessageStreamEventUnion">MessageStreamEventUnion</a>
- <a href="https://pkg.go.dev/github.com/anthropics/anthropic-sdk-go/v2">anthropic</a>.<a href="https://pkg.go.dev/github.com/anthropics/anthropic-sdk-go/v2#RedactedThinkingBlock">RedactedThinkingBlock</a>
- <a href="https://pkg.go.dev/github.com/anthropics/anthropic-sdk-go/v2">anthropic</a>.<a href="https://pkg.go.dev/github.com/anthropics/anthropic-sdk-go/v2#RefusalStopDetails">RefusalStopDetails</a>
- <a href="https://pkg.go.dev/github.com/anthropics/anthropic-sdk-go/v2">anthropic</a>.<a href="https://pkg.go.dev/github.com/anthropics/anthropic-sdk-go/v2#SchemaCompilationRateLimitExceededErrorDetails">SchemaCompilationRateLimitExceededErrorDetails</a>
- <a href="https://pkg.go.dev/github.com/anthropics/anthropic-sdk-go/v2">anthropic</a>.<a href="https://pkg.go.dev/github.com/anthropics/anthropic-sdk-go/v2#ServerToolCaller">ServerToolCaller</a>
- <a href="https://pkg.go.dev/github.com/anthropics/anthropic-sdk-go/v2">anthropic</a>.<a href="https://pkg.go.dev/github.com/anthropics/anthropic-sdk-go/v2#ServerToolCaller20260120">ServerToolCaller20260120</a>
- <a href="https://pkg.go.dev/github.com/anthropics/anthropic-sdk-go/v2">anthropic</a>.<a href="https://pkg.go.dev/github.com/anthropics/anthropic-sdk-go/v2#ServerToolUsage">ServerToolUsage</a>
- <a href="https://pkg.go.dev/github.com/anthropics/anthropic-sdk-go/v2">anthropic</a>.<a href="https://pkg.go.dev/github.com/anthropics/anthropic-sdk-go/v2#ServerToolUseBlock">ServerToolUseBlock</a>
- <a href="https://pkg.go.dev/github.com/anthropics/anthropic-sdk-go/v2">anthropic</a>.<a href="https://pkg.go.dev/github.com/anthropics/anthropic-sdk-go/v2#SignatureDelta">SignatureDelta</a>
- <a href="https://pkg.go.dev/github.com/anthropics/anthropic-sdk-go/v2">anthropic</a>.<a href="https://pkg.go.dev/github.com/anthropics/anthropic-sdk-go/v2#StopReason">StopReason</a>
- <a href="https://pkg.go.dev/github.com/anthropics/anthropic-sdk-go/v2">anthropic</a>.<a href="https://pkg.go.dev/github.com/anthropics/anthropic-sdk-go/v2#TextBlock">TextBlock</a>
- <a href="https://pkg.go.dev/github.com/anthropics/anthropic-sdk-go/v2">anthropic</a>.<a href="https://pkg.go.dev/github.com/anthropics/anthropic-sdk-go/v2#TextCitationUnion">TextCitationUnion</a>
- <a href="https://pkg.go.dev/github.com/anthropics/anthropic-sdk-go/v2">anthropic</a>.<a href="https://pkg.go.dev/github.com/anthropics/anthropic-sdk-go/v2#TextDelta">TextDelta</a>
- <a href="https://pkg.go.dev/github.com/anthropics/anthropic-sdk-go/v2">anthropic</a>.<a href="https://pkg.go.dev/github.com/anthropics/anthropic-sdk-go/v2#TextEditorCodeExecutionCreateResultBlock">TextEditorCodeExecutionCreateResultBlock</a>
- <a href="https://pkg.go.dev/github.com/anthropics/anthropic-sdk-go/v2">anthropic</a>.<a href="https://pkg.go.dev/github.com/anthropics/anthropic-sdk-go/v2#TextEditorCodeExecutionStrReplaceResultBlock">TextEditorCodeExecutionStrReplaceResultBlock</a>
- <a href="https://pkg.go.dev/github.com/anthropics/anthropic-sdk-go/v2">anthropic</a>.<a href="https://pkg.go.dev/github.com/anthropics/anthropic-sdk-go/v2#TextEditorCodeExecutionToolResultBlock">TextEditorCodeExecutionToolResultBlock</a>
- <a href="https://pkg.go.dev/github.com/anthropics/anthropic-sdk-go/v2">anthropic</a>.<a href="https://pkg.go.dev/github.com/anthropics/anthropic-sdk-go/v2#TextEditorCodeExecutionToolResultErrorCode">TextEditorCodeExecutionToolResultErrorCode</a>
- <a href="https://pkg.go.dev/github.com/anthropics/anthropic-sdk-go/v2">anthropic</a>.<a href="https://pkg.go.dev/github.com/anthropics/anthropic-sdk-go/v2#TextEditorCodeExecutionToolResultErrorObject">TextEditorCodeExecutionToolResultErrorObject</a>
- <a href="https://pkg.go.dev/github.com/anthropics/anthropic-sdk-go/v2">anthropic</a>.<a href="https://pkg.go.dev/github.com/anthropics/anthropic-sdk-go/v2#TextEditorCodeExecutionViewResultBlock">TextEditorCodeExecutionViewResultBlock</a>
- <a href="https://pkg.go.dev/github.com/anthropics/anthropic-sdk-go/v2">anthropic</a>.<a href="https://pkg.go.dev/github.com/anthropics/anthropic-sdk-go/v2#ThinkingBlock">ThinkingBlock</a>
- <a href="https://pkg.go.dev/github.com/anthropics/anthropic-sdk-go/v2">anthropic</a>.<a href="https://pkg.go.dev/github.com/anthropics/anthropic-sdk-go/v2#ThinkingDelta">ThinkingDelta</a>
- <a href="https://pkg.go.dev/github.com/anthropics/anthropic-sdk-go/v2">anthropic</a>.<a href="https://pkg.go.dev/github.com/anthropics/anthropic-sdk-go/v2#ThreadAlreadyContinuedErrorDetails">ThreadAlreadyContinuedErrorDetails</a>
- <a href="https://pkg.go.dev/github.com/anthropics/anthropic-sdk-go/v2">anthropic</a>.<a href="https://pkg.go.dev/github.com/anthropics/anthropic-sdk-go/v2#ThreadContinueInFlightErrorDetails">ThreadContinueInFlightErrorDetails</a>
- <a href="https://pkg.go.dev/github.com/anthropics/anthropic-sdk-go/v2">anthropic</a>.<a href="https://pkg.go.dev/github.com/anthropics/anthropic-sdk-go/v2#ThreadFingerprintMismatchErrorDetails">ThreadFingerprintMismatchErrorDetails</a>
- <a href="https://pkg.go.dev/github.com/anthropics/anthropic-sdk-go/v2">anthropic</a>.<a href="https://pkg.go.dev/github.com/anthropics/anthropic-sdk-go/v2#ThreadNotFoundErrorDetails">ThreadNotFoundErrorDetails</a>
- <a href="https://pkg.go.dev/github.com/anthropics/anthropic-sdk-go/v2">anthropic</a>.<a href="https://pkg.go.dev/github.com/anthropics/anthropic-sdk-go/v2#ThreadUnsupportedFeatureName">ThreadUnsupportedFeatureName</a>
- <a href="https://pkg.go.dev/github.com/anthropics/anthropic-sdk-go/v2">anthropic</a>.<a href="https://pkg.go.dev/github.com/anthropics/anthropic-sdk-go/v2#ThreadUnsupportedRequestErrorDetails">ThreadUnsupportedRequestErrorDetails</a>
- <a href="https://pkg.go.dev/github.com/anthropics/anthropic-sdk-go/v2">anthropic</a>.<a href="https://pkg.go.dev/github.com/anthropics/anthropic-sdk-go/v2#ToolNameConflictErrorDetails">ToolNameConflictErrorDetails</a>
- <a href="https://pkg.go.dev/github.com/anthropics/anthropic-sdk-go/v2">anthropic</a>.<a href="https://pkg.go.dev/github.com/anthropics/anthropic-sdk-go/v2#ToolReferenceBlock">ToolReferenceBlock</a>
- <a href="https://pkg.go.dev/github.com/anthropics/anthropic-sdk-go/v2">anthropic</a>.<a href="https://pkg.go.dev/github.com/anthropics/anthropic-sdk-go/v2#ToolReferenceUnresolvedErrorDetails">ToolReferenceUnresolvedErrorDetails</a>
- <a href="https://pkg.go.dev/github.com/anthropics/anthropic-sdk-go/v2">anthropic</a>.<a href="https://pkg.go.dev/github.com/anthropics/anthropic-sdk-go/v2#ToolSearchToolResultBlock">ToolSearchToolResultBlock</a>
- <a href="https://pkg.go.dev/github.com/anthropics/anthropic-sdk-go/v2">anthropic</a>.<a href="https://pkg.go.dev/github.com/anthropics/anthropic-sdk-go/v2#ToolSearchToolResultErrorCode">ToolSearchToolResultErrorCode</a>
- <a href="https://pkg.go.dev/github.com/anthropics/anthropic-sdk-go/v2">anthropic</a>.<a href="https://pkg.go.dev/github.com/anthropics/anthropic-sdk-go/v2#ToolSearchToolResultErrorObject">ToolSearchToolResultErrorObject</a>
- <a href="https://pkg.go.dev/github.com/anthropics/anthropic-sdk-go/v2">anthropic</a>.<a href="https://pkg.go.dev/github.com/anthropics/anthropic-sdk-go/v2#ToolSearchToolSearchResultBlock">ToolSearchToolSearchResultBlock</a>
- <a href="https://pkg.go.dev/github.com/anthropics/anthropic-sdk-go/v2">anthropic</a>.<a href="https://pkg.go.dev/github.com/anthropics/anthropic-sdk-go/v2#ToolUseBlock">ToolUseBlock</a>
- <a href="https://pkg.go.dev/github.com/anthropics/anthropic-sdk-go/v2">anthropic</a>.<a href="https://pkg.go.dev/github.com/anthropics/anthropic-sdk-go/v2#ToolUseCallerUnion">ToolUseCallerUnion</a>
- <a href="https://pkg.go.dev/github.com/anthropics/anthropic-sdk-go/v2">anthropic</a>.<a href="https://pkg.go.dev/github.com/anthropics/anthropic-sdk-go/v2#ToolsetToolUseBlockUnion">ToolsetToolUseBlockUnion</a>
- <a href="https://pkg.go.dev/github.com/anthropics/anthropic-sdk-go/v2">anthropic</a>.<a href="https://pkg.go.dev/github.com/anthropics/anthropic-sdk-go/v2#Usage">Usage</a>
- <a href="https://pkg.go.dev/github.com/anthropics/anthropic-sdk-go/v2">anthropic</a>.<a href="https://pkg.go.dev/github.com/anthropics/anthropic-sdk-go/v2#WebFetchBlock">WebFetchBlock</a>
- <a href="https://pkg.go.dev/github.com/anthropics/anthropic-sdk-go/v2">anthropic</a>.<a href="https://pkg.go.dev/github.com/anthropics/anthropic-sdk-go/v2#WebFetchToolResultBlock">WebFetchToolResultBlock</a>
- <a href="https://pkg.go.dev/github.com/anthropics/anthropic-sdk-go/v2">anthropic</a>.<a href="https://pkg.go.dev/github.com/anthropics/anthropic-sdk-go/v2#WebFetchToolResultErrorBlock">WebFetchToolResultErrorBlock</a>
- <a href="https://pkg.go.dev/github.com/anthropics/anthropic-sdk-go/v2">anthropic</a>.<a href="https://pkg.go.dev/github.com/anthropics/anthropic-sdk-go/v2#WebFetchToolResultErrorCode">WebFetchToolResultErrorCode</a>
- <a href="https://pkg.go.dev/github.com/anthropics/anthropic-sdk-go/v2">anthropic</a>.<a href="https://pkg.go.dev/github.com/anthropics/anthropic-sdk-go/v2#WebSearchResultBlock">WebSearchResultBlock</a>
- <a href="https://pkg.go.dev/github.com/anthropics/anthropic-sdk-go/v2">anthropic</a>.<a href="https://pkg.go.dev/github.com/anthropics/anthropic-sdk-go/v2#WebSearchToolResultBlock">WebSearchToolResultBlock</a>
- <a href="https://pkg.go.dev/github.com/anthropics/anthropic-sdk-go/v2">anthropic</a>.<a href="https://pkg.go.dev/github.com/anthropics/anthropic-sdk-go/v2#WebSearchToolResultBlockContentUnion">WebSearchToolResultBlockContentUnion</a>
- <a href="https://pkg.go.dev/github.com/anthropics/anthropic-sdk-go/v2">anthropic</a>.<a href="https://pkg.go.dev/github.com/anthropics/anthropic-sdk-go/v2#WebSearchToolResultErrorCode">WebSearchToolResultErrorCode</a>
- <a href="https://pkg.go.dev/github.com/anthropics/anthropic-sdk-go/v2">anthropic</a>.<a href="https://pkg.go.dev/github.com/anthropics/anthropic-sdk-go/v2#WebSearchToolResultErrorObject">WebSearchToolResultErrorObject</a>

Methods:

- <code title="post /v1/messages">client.Messages.<a href="https://pkg.go.dev/github.com/anthropics/anthropic-sdk-go/v2#MessageService.New">New</a>(ctx <a href="https://pkg.go.dev/context">context</a>.<a href="https://pkg.go.dev/context#Context">Context</a>, params <a href="https://pkg.go.dev/github.com/anthropics/anthropic-sdk-go/v2">anthropic</a>.<a href="https://pkg.go.dev/github.com/anthropics/anthropic-sdk-go/v2#MessageNewParams">MessageNewParams</a>) (\*<a href="https://pkg.go.dev/github.com/anthropics/anthropic-sdk-go/v2">anthropic</a>.<a href="https://pkg.go.dev/github.com/anthropics/anthropic-sdk-go/v2#Message">Message</a>, <a href="https://pkg.go.dev/builtin#error">error</a>)</code>
- <code title="post /v1/messages/count_tokens">client.Messages.<a href="https://pkg.go.dev/github.com/anthropics/anthropic-sdk-go/v2#MessageService.CountTokens">CountTokens</a>(ctx <a href="https://pkg.go.dev/context">context</a>.<a href="https://pkg.go.dev/context#Context">Context</a>, params <a href="https://pkg.go.dev/github.com/anthropics/anthropic-sdk-go/v2">anthropic</a>.<a href="https://pkg.go.dev/github.com/anthropics/anthropic-sdk-go/v2#MessageCountTokensParams">MessageCountTokensParams</a>) (\*<a href="https://pkg.go.dev/github.com/anthropics/anthropic-sdk-go/v2">anthropic</a>.<a href="https://pkg.go.dev/github.com/anthropics/anthropic-sdk-go/v2#MessageTokensCount">MessageTokensCount</a>, <a href="https://pkg.go.dev/builtin#error">error</a>)</code>

## Batches

Response Types:

- <a href="https://pkg.go.dev/github.com/anthropics/anthropic-sdk-go/v2">anthropic</a>.<a href="https://pkg.go.dev/github.com/anthropics/anthropic-sdk-go/v2#DeletedMessageBatch">DeletedMessageBatch</a>
- <a href="https://pkg.go.dev/github.com/anthropics/anthropic-sdk-go/v2">anthropic</a>.<a href="https://pkg.go.dev/github.com/anthropics/anthropic-sdk-go/v2#MessageBatch">MessageBatch</a>
- <a href="https://pkg.go.dev/github.com/anthropics/anthropic-sdk-go/v2">anthropic</a>.<a href="https://pkg.go.dev/github.com/anthropics/anthropic-sdk-go/v2#MessageBatchCanceledResult">MessageBatchCanceledResult</a>
- <a href="https://pkg.go.dev/github.com/anthropics/anthropic-sdk-go/v2">anthropic</a>.<a href="https://pkg.go.dev/github.com/anthropics/anthropic-sdk-go/v2#MessageBatchErroredResult">MessageBatchErroredResult</a>
- <a href="https://pkg.go.dev/github.com/anthropics/anthropic-sdk-go/v2">anthropic</a>.<a href="https://pkg.go.dev/github.com/anthropics/anthropic-sdk-go/v2#MessageBatchExpiredResult">MessageBatchExpiredResult</a>
- <a href="https://pkg.go.dev/github.com/anthropics/anthropic-sdk-go/v2">anthropic</a>.<a href="https://pkg.go.dev/github.com/anthropics/anthropic-sdk-go/v2#MessageBatchIndividualResponse">MessageBatchIndividualResponse</a>
- <a href="https://pkg.go.dev/github.com/anthropics/anthropic-sdk-go/v2">anthropic</a>.<a href="https://pkg.go.dev/github.com/anthropics/anthropic-sdk-go/v2#MessageBatchRequestCounts">MessageBatchRequestCounts</a>
- <a href="https://pkg.go.dev/github.com/anthropics/anthropic-sdk-go/v2">anthropic</a>.<a href="https://pkg.go.dev/github.com/anthropics/anthropic-sdk-go/v2#MessageBatchResultUnion">MessageBatchResultUnion</a>
- <a href="https://pkg.go.dev/github.com/anthropics/anthropic-sdk-go/v2">anthropic</a>.<a href="https://pkg.go.dev/github.com/anthropics/anthropic-sdk-go/v2#MessageBatchSucceededResult">MessageBatchSucceededResult</a>

Methods:

- <code title="post /v1/messages/batches">client.Messages.Batches.<a href="https://pkg.go.dev/github.com/anthropics/anthropic-sdk-go/v2#MessageBatchService.New">New</a>(ctx <a href="https://pkg.go.dev/context">context</a>.<a href="https://pkg.go.dev/context#Context">Context</a>, params <a href="https://pkg.go.dev/github.com/anthropics/anthropic-sdk-go/v2">anthropic</a>.<a href="https://pkg.go.dev/github.com/anthropics/anthropic-sdk-go/v2#MessageBatchNewParams">MessageBatchNewParams</a>) (\*<a href="https://pkg.go.dev/github.com/anthropics/anthropic-sdk-go/v2">anthropic</a>.<a href="https://pkg.go.dev/github.com/anthropics/anthropic-sdk-go/v2#MessageBatch">MessageBatch</a>, <a href="https://pkg.go.dev/builtin#error">error</a>)</code>
- <code title="get /v1/messages/batches/{message_batch_id}">client.Messages.Batches.<a href="https://pkg.go.dev/github.com/anthropics/anthropic-sdk-go/v2#MessageBatchService.Get">Get</a>(ctx <a href="https://pkg.go.dev/context">context</a>.<a href="https://pkg.go.dev/context#Context">Context</a>, messageBatchID <a href="https://pkg.go.dev/builtin#string">string</a>, query <a href="https://pkg.go.dev/github.com/anthropics/anthropic-sdk-go/v2">anthropic</a>.<a href="https://pkg.go.dev/github.com/anthropics/anthropic-sdk-go/v2#MessageBatchGetParams">MessageBatchGetParams</a>) (\*<a href="https://pkg.go.dev/github.com/anthropics/anthropic-sdk-go/v2">anthropic</a>.<a href="https://pkg.go.dev/github.com/anthropics/anthropic-sdk-go/v2#MessageBatch">MessageBatch</a>, <a href="https://pkg.go.dev/builtin#error">error</a>)</code>
- <code title="get /v1/messages/batches">client.Messages.Batches.<a href="https://pkg.go.dev/github.com/anthropics/anthropic-sdk-go/v2#MessageBatchService.List">List</a>(ctx <a href="https://pkg.go.dev/context">context</a>.<a href="https://pkg.go.dev/context#Context">Context</a>, params <a href="https://pkg.go.dev/github.com/anthropics/anthropic-sdk-go/v2">anthropic</a>.<a href="https://pkg.go.dev/github.com/anthropics/anthropic-sdk-go/v2#MessageBatchListParams">MessageBatchListParams</a>) (\*<a href="https://pkg.go.dev/github.com/anthropics/anthropic-sdk-go/v2/packages/pagination">pagination</a>.<a href="https://pkg.go.dev/github.com/anthropics/anthropic-sdk-go/v2/packages/pagination#Page">Page</a>[<a href="https://pkg.go.dev/github.com/anthropics/anthropic-sdk-go/v2">anthropic</a>.<a href="https://pkg.go.dev/github.com/anthropics/anthropic-sdk-go/v2#MessageBatch">MessageBatch</a>], <a href="https://pkg.go.dev/builtin#error">error</a>)</code>
- <code title="delete /v1/messages/batches/{message_batch_id}">client.Messages.Batches.<a href="https://pkg.go.dev/github.com/anthropics/anthropic-sdk-go/v2#MessageBatchService.Delete">Delete</a>(ctx <a href="https://pkg.go.dev/context">context</a>.<a href="https://pkg.go.dev/context#Context">Context</a>, messageBatchID <a href="https://pkg.go.dev/builtin#string">string</a>, body <a href="https://pkg.go.dev/github.com/anthropics/anthropic-sdk-go/v2">anthropic</a>.<a href="https://pkg.go.dev/github.com/anthropics/anthropic-sdk-go/v2#MessageBatchDeleteParams">MessageBatchDeleteParams</a>) (\*<a href="https://pkg.go.dev/github.com/anthropics/anthropic-sdk-go/v2">anthropic</a>.<a href="https://pkg.go.dev/github.com/anthropics/anthropic-sdk-go/v2#DeletedMessageBatch">DeletedMessageBatch</a>, <a href="https://pkg.go.dev/builtin#error">error</a>)</code>
- <code title="post /v1/messages/batches/{message_batch_id}/cancel">client.Messages.Batches.<a href="https://pkg.go.dev/github.com/anthropics/anthropic-sdk-go/v2#MessageBatchService.Cancel">Cancel</a>(ctx <a href="https://pkg.go.dev/context">context</a>.<a href="https://pkg.go.dev/context#Context">Context</a>, messageBatchID <a href="https://pkg.go.dev/builtin#string">string</a>, body <a href="https://pkg.go.dev/github.com/anthropics/anthropic-sdk-go/v2">anthropic</a>.<a href="https://pkg.go.dev/github.com/anthropics/anthropic-sdk-go/v2#MessageBatchCancelParams">MessageBatchCancelParams</a>) (\*<a href="https://pkg.go.dev/github.com/anthropics/anthropic-sdk-go/v2">anthropic</a>.<a href="https://pkg.go.dev/github.com/anthropics/anthropic-sdk-go/v2#MessageBatch">MessageBatch</a>, <a href="https://pkg.go.dev/builtin#error">error</a>)</code>
- <code title="get /v1/messages/batches/{message_batch_id}/results">client.Messages.Batches.<a href="https://pkg.go.dev/github.com/anthropics/anthropic-sdk-go/v2#MessageBatchService.ResultsStreaming">ResultsStreaming</a>(ctx <a href="https://pkg.go.dev/context">context</a>.<a href="https://pkg.go.dev/context#Context">Context</a>, messageBatchID <a href="https://pkg.go.dev/builtin#string">string</a>, query <a href="https://pkg.go.dev/github.com/anthropics/anthropic-sdk-go/v2">anthropic</a>.<a href="https://pkg.go.dev/github.com/anthropics/anthropic-sdk-go/v2#MessageBatchResultsParams">MessageBatchResultsParams</a>) \*<a href="https://pkg.go.dev/github.com/anthropics/anthropic-sdk-go/v2/packages/jsonl">jsonl</a>.<a href="https://pkg.go.dev/github.com/anthropics/anthropic-sdk-go/v2/packages/jsonl#Stream">Stream</a>[<a href="https://pkg.go.dev/github.com/anthropics/anthropic-sdk-go/v2">anthropic</a>.<a href="https://pkg.go.dev/github.com/anthropics/anthropic-sdk-go/v2#MessageBatchIndividualResponse">MessageBatchIndividualResponse</a>]</code>

# Models

Response Types:

- <a href="https://pkg.go.dev/github.com/anthropics/anthropic-sdk-go/v2">anthropic</a>.<a href="https://pkg.go.dev/github.com/anthropics/anthropic-sdk-go/v2#CapabilitySupport">CapabilitySupport</a>
- <a href="https://pkg.go.dev/github.com/anthropics/anthropic-sdk-go/v2">anthropic</a>.<a href="https://pkg.go.dev/github.com/anthropics/anthropic-sdk-go/v2#ContextManagementCapability">ContextManagementCapability</a>
- <a href="https://pkg.go.dev/github.com/anthropics/anthropic-sdk-go/v2">anthropic</a>.<a href="https://pkg.go.dev/github.com/anthropics/anthropic-sdk-go/v2#EffortCapability">EffortCapability</a>
- <a href="https://pkg.go.dev/github.com/anthropics/anthropic-sdk-go/v2">anthropic</a>.<a href="https://pkg.go.dev/github.com/anthropics/anthropic-sdk-go/v2#ModelCapabilities">ModelCapabilities</a>
- <a href="https://pkg.go.dev/github.com/anthropics/anthropic-sdk-go/v2">anthropic</a>.<a href="https://pkg.go.dev/github.com/anthropics/anthropic-sdk-go/v2#ModelInfo">ModelInfo</a>
- <a href="https://pkg.go.dev/github.com/anthropics/anthropic-sdk-go/v2">anthropic</a>.<a href="https://pkg.go.dev/github.com/anthropics/anthropic-sdk-go/v2#ModelLine">ModelLine</a>
- <a href="https://pkg.go.dev/github.com/anthropics/anthropic-sdk-go/v2">anthropic</a>.<a href="https://pkg.go.dev/github.com/anthropics/anthropic-sdk-go/v2#ServerToolsCapability">ServerToolsCapability</a>
- <a href="https://pkg.go.dev/github.com/anthropics/anthropic-sdk-go/v2">anthropic</a>.<a href="https://pkg.go.dev/github.com/anthropics/anthropic-sdk-go/v2#ThinkingCapability">ThinkingCapability</a>
- <a href="https://pkg.go.dev/github.com/anthropics/anthropic-sdk-go/v2">anthropic</a>.<a href="https://pkg.go.dev/github.com/anthropics/anthropic-sdk-go/v2#ThinkingTypes">ThinkingTypes</a>

Methods:

- <code title="get /v1/models/{model_id}">client.Models.<a href="https://pkg.go.dev/github.com/anthropics/anthropic-sdk-go/v2#ModelService.Get">Get</a>(ctx <a href="https://pkg.go.dev/context">context</a>.<a href="https://pkg.go.dev/context#Context">Context</a>, modelID <a href="https://pkg.go.dev/builtin#string">string</a>, query <a href="https://pkg.go.dev/github.com/anthropics/anthropic-sdk-go/v2">anthropic</a>.<a href="https://pkg.go.dev/github.com/anthropics/anthropic-sdk-go/v2#ModelGetParams">ModelGetParams</a>) (\*<a href="https://pkg.go.dev/github.com/anthropics/anthropic-sdk-go/v2">anthropic</a>.<a href="https://pkg.go.dev/github.com/anthropics/anthropic-sdk-go/v2#ModelInfo">ModelInfo</a>, <a href="https://pkg.go.dev/builtin#error">error</a>)</code>
- <code title="get /v1/models">client.Models.<a href="https://pkg.go.dev/github.com/anthropics/anthropic-sdk-go/v2#ModelService.List">List</a>(ctx <a href="https://pkg.go.dev/context">context</a>.<a href="https://pkg.go.dev/context#Context">Context</a>, params <a href="https://pkg.go.dev/github.com/anthropics/anthropic-sdk-go/v2">anthropic</a>.<a href="https://pkg.go.dev/github.com/anthropics/anthropic-sdk-go/v2#ModelListParams">ModelListParams</a>) (\*<a href="https://pkg.go.dev/github.com/anthropics/anthropic-sdk-go/v2/packages/pagination">pagination</a>.<a href="https://pkg.go.dev/github.com/anthropics/anthropic-sdk-go/v2/packages/pagination#Page">Page</a>[<a href="https://pkg.go.dev/github.com/anthropics/anthropic-sdk-go/v2">anthropic</a>.<a href="https://pkg.go.dev/github.com/anthropics/anthropic-sdk-go/v2#ModelInfo">ModelInfo</a>], <a href="https://pkg.go.dev/builtin#error">error</a>)</code>

# Files

Response Types:

- <a href="https://pkg.go.dev/github.com/anthropics/anthropic-sdk-go/v2">anthropic</a>.<a href="https://pkg.go.dev/github.com/anthropics/anthropic-sdk-go/v2#DeletedFile">DeletedFile</a>
- <a href="https://pkg.go.dev/github.com/anthropics/anthropic-sdk-go/v2">anthropic</a>.<a href="https://pkg.go.dev/github.com/anthropics/anthropic-sdk-go/v2#FileExpiredErrorDetails">FileExpiredErrorDetails</a>
- <a href="https://pkg.go.dev/github.com/anthropics/anthropic-sdk-go/v2">anthropic</a>.<a href="https://pkg.go.dev/github.com/anthropics/anthropic-sdk-go/v2#FileMetadata">FileMetadata</a>
- <a href="https://pkg.go.dev/github.com/anthropics/anthropic-sdk-go/v2">anthropic</a>.<a href="https://pkg.go.dev/github.com/anthropics/anthropic-sdk-go/v2#FileNotDownloadableErrorDetails">FileNotDownloadableErrorDetails</a>
- <a href="https://pkg.go.dev/github.com/anthropics/anthropic-sdk-go/v2">anthropic</a>.<a href="https://pkg.go.dev/github.com/anthropics/anthropic-sdk-go/v2#StorageQuotaExceededErrorDetails">StorageQuotaExceededErrorDetails</a>

Methods:

- <code title="get /v1/files">client.Files.<a href="https://pkg.go.dev/github.com/anthropics/anthropic-sdk-go/v2#FileService.List">List</a>(ctx <a href="https://pkg.go.dev/context">context</a>.<a href="https://pkg.go.dev/context#Context">Context</a>, params <a href="https://pkg.go.dev/github.com/anthropics/anthropic-sdk-go/v2">anthropic</a>.<a href="https://pkg.go.dev/github.com/anthropics/anthropic-sdk-go/v2#FileListParams">FileListParams</a>) (\*<a href="https://pkg.go.dev/github.com/anthropics/anthropic-sdk-go/v2/packages/pagination">pagination</a>.<a href="https://pkg.go.dev/github.com/anthropics/anthropic-sdk-go/v2/packages/pagination#PageCursor">PageCursor</a>[<a href="https://pkg.go.dev/github.com/anthropics/anthropic-sdk-go/v2">anthropic</a>.<a href="https://pkg.go.dev/github.com/anthropics/anthropic-sdk-go/v2#FileMetadata">FileMetadata</a>], <a href="https://pkg.go.dev/builtin#error">error</a>)</code>
- <code title="delete /v1/files/{file_id}">client.Files.<a href="https://pkg.go.dev/github.com/anthropics/anthropic-sdk-go/v2#FileService.Delete">Delete</a>(ctx <a href="https://pkg.go.dev/context">context</a>.<a href="https://pkg.go.dev/context#Context">Context</a>, fileID <a href="https://pkg.go.dev/builtin#string">string</a>, body <a href="https://pkg.go.dev/github.com/anthropics/anthropic-sdk-go/v2">anthropic</a>.<a href="https://pkg.go.dev/github.com/anthropics/anthropic-sdk-go/v2#FileDeleteParams">FileDeleteParams</a>) (\*<a href="https://pkg.go.dev/github.com/anthropics/anthropic-sdk-go/v2">anthropic</a>.<a href="https://pkg.go.dev/github.com/anthropics/anthropic-sdk-go/v2#DeletedFile">DeletedFile</a>, <a href="https://pkg.go.dev/builtin#error">error</a>)</code>
- <code title="get /v1/files/{file_id}/content">client.Files.<a href="https://pkg.go.dev/github.com/anthropics/anthropic-sdk-go/v2#FileService.Download">Download</a>(ctx <a href="https://pkg.go.dev/context">context</a>.<a href="https://pkg.go.dev/context#Context">Context</a>, fileID <a href="https://pkg.go.dev/builtin#string">string</a>, query <a href="https://pkg.go.dev/github.com/anthropics/anthropic-sdk-go/v2">anthropic</a>.<a href="https://pkg.go.dev/github.com/anthropics/anthropic-sdk-go/v2#FileDownloadParams">FileDownloadParams</a>) (\*http.Response, <a href="https://pkg.go.dev/builtin#error">error</a>)</code>
- <code title="get /v1/files/{file_id}">client.Files.<a href="https://pkg.go.dev/github.com/anthropics/anthropic-sdk-go/v2#FileService.GetMetadata">GetMetadata</a>(ctx <a href="https://pkg.go.dev/context">context</a>.<a href="https://pkg.go.dev/context#Context">Context</a>, fileID <a href="https://pkg.go.dev/builtin#string">string</a>, query <a href="https://pkg.go.dev/github.com/anthropics/anthropic-sdk-go/v2">anthropic</a>.<a href="https://pkg.go.dev/github.com/anthropics/anthropic-sdk-go/v2#FileGetMetadataParams">FileGetMetadataParams</a>) (\*<a href="https://pkg.go.dev/github.com/anthropics/anthropic-sdk-go/v2">anthropic</a>.<a href="https://pkg.go.dev/github.com/anthropics/anthropic-sdk-go/v2#FileMetadata">FileMetadata</a>, <a href="https://pkg.go.dev/builtin#error">error</a>)</code>
- <code title="post /v1/files">client.Files.<a href="https://pkg.go.dev/github.com/anthropics/anthropic-sdk-go/v2#FileService.Upload">Upload</a>(ctx <a href="https://pkg.go.dev/context">context</a>.<a href="https://pkg.go.dev/context#Context">Context</a>, params <a href="https://pkg.go.dev/github.com/anthropics/anthropic-sdk-go/v2">anthropic</a>.<a href="https://pkg.go.dev/github.com/anthropics/anthropic-sdk-go/v2#FileUploadParams">FileUploadParams</a>) (\*<a href="https://pkg.go.dev/github.com/anthropics/anthropic-sdk-go/v2">anthropic</a>.<a href="https://pkg.go.dev/github.com/anthropics/anthropic-sdk-go/v2#FileMetadata">FileMetadata</a>, <a href="https://pkg.go.dev/builtin#error">error</a>)</code>

# Skills

Response Types:

- <a href="https://pkg.go.dev/github.com/anthropics/anthropic-sdk-go/v2">anthropic</a>.<a href="https://pkg.go.dev/github.com/anthropics/anthropic-sdk-go/v2#DeletedSkill">DeletedSkill</a>
- <a href="https://pkg.go.dev/github.com/anthropics/anthropic-sdk-go/v2">anthropic</a>.<a href="https://pkg.go.dev/github.com/anthropics/anthropic-sdk-go/v2#Skill">Skill</a>
- <a href="https://pkg.go.dev/github.com/anthropics/anthropic-sdk-go/v2">anthropic</a>.<a href="https://pkg.go.dev/github.com/anthropics/anthropic-sdk-go/v2#SkillReadBlockedUndecryptableErrorDetails">SkillReadBlockedUndecryptableErrorDetails</a>
- <a href="https://pkg.go.dev/github.com/anthropics/anthropic-sdk-go/v2">anthropic</a>.<a href="https://pkg.go.dev/github.com/anthropics/anthropic-sdk-go/v2#SkillSource">SkillSource</a>

Methods:

- <code title="post /v1/skills">client.Skills.<a href="https://pkg.go.dev/github.com/anthropics/anthropic-sdk-go/v2#SkillService.New">New</a>(ctx <a href="https://pkg.go.dev/context">context</a>.<a href="https://pkg.go.dev/context#Context">Context</a>, params <a href="https://pkg.go.dev/github.com/anthropics/anthropic-sdk-go/v2">anthropic</a>.<a href="https://pkg.go.dev/github.com/anthropics/anthropic-sdk-go/v2#SkillNewParams">SkillNewParams</a>) (\*<a href="https://pkg.go.dev/github.com/anthropics/anthropic-sdk-go/v2">anthropic</a>.<a href="https://pkg.go.dev/github.com/anthropics/anthropic-sdk-go/v2#Skill">Skill</a>, <a href="https://pkg.go.dev/builtin#error">error</a>)</code>
- <code title="get /v1/skills/{skill_id}">client.Skills.<a href="https://pkg.go.dev/github.com/anthropics/anthropic-sdk-go/v2#SkillService.Get">Get</a>(ctx <a href="https://pkg.go.dev/context">context</a>.<a href="https://pkg.go.dev/context#Context">Context</a>, skillID <a href="https://pkg.go.dev/builtin#string">string</a>, query <a href="https://pkg.go.dev/github.com/anthropics/anthropic-sdk-go/v2">anthropic</a>.<a href="https://pkg.go.dev/github.com/anthropics/anthropic-sdk-go/v2#SkillGetParams">SkillGetParams</a>) (\*<a href="https://pkg.go.dev/github.com/anthropics/anthropic-sdk-go/v2">anthropic</a>.<a href="https://pkg.go.dev/github.com/anthropics/anthropic-sdk-go/v2#Skill">Skill</a>, <a href="https://pkg.go.dev/builtin#error">error</a>)</code>
- <code title="get /v1/skills">client.Skills.<a href="https://pkg.go.dev/github.com/anthropics/anthropic-sdk-go/v2#SkillService.List">List</a>(ctx <a href="https://pkg.go.dev/context">context</a>.<a href="https://pkg.go.dev/context#Context">Context</a>, params <a href="https://pkg.go.dev/github.com/anthropics/anthropic-sdk-go/v2">anthropic</a>.<a href="https://pkg.go.dev/github.com/anthropics/anthropic-sdk-go/v2#SkillListParams">SkillListParams</a>) (\*<a href="https://pkg.go.dev/github.com/anthropics/anthropic-sdk-go/v2/packages/pagination">pagination</a>.<a href="https://pkg.go.dev/github.com/anthropics/anthropic-sdk-go/v2/packages/pagination#PageCursor">PageCursor</a>[<a href="https://pkg.go.dev/github.com/anthropics/anthropic-sdk-go/v2">anthropic</a>.<a href="https://pkg.go.dev/github.com/anthropics/anthropic-sdk-go/v2#Skill">Skill</a>], <a href="https://pkg.go.dev/builtin#error">error</a>)</code>
- <code title="delete /v1/skills/{skill_id}">client.Skills.<a href="https://pkg.go.dev/github.com/anthropics/anthropic-sdk-go/v2#SkillService.Delete">Delete</a>(ctx <a href="https://pkg.go.dev/context">context</a>.<a href="https://pkg.go.dev/context#Context">Context</a>, skillID <a href="https://pkg.go.dev/builtin#string">string</a>, body <a href="https://pkg.go.dev/github.com/anthropics/anthropic-sdk-go/v2">anthropic</a>.<a href="https://pkg.go.dev/github.com/anthropics/anthropic-sdk-go/v2#SkillDeleteParams">SkillDeleteParams</a>) (\*<a href="https://pkg.go.dev/github.com/anthropics/anthropic-sdk-go/v2">anthropic</a>.<a href="https://pkg.go.dev/github.com/anthropics/anthropic-sdk-go/v2#DeletedSkill">DeletedSkill</a>, <a href="https://pkg.go.dev/builtin#error">error</a>)</code>

## Versions

Response Types:

- <a href="https://pkg.go.dev/github.com/anthropics/anthropic-sdk-go/v2">anthropic</a>.<a href="https://pkg.go.dev/github.com/anthropics/anthropic-sdk-go/v2#DeletedSkillVersion">DeletedSkillVersion</a>
- <a href="https://pkg.go.dev/github.com/anthropics/anthropic-sdk-go/v2">anthropic</a>.<a href="https://pkg.go.dev/github.com/anthropics/anthropic-sdk-go/v2#SkillVersion">SkillVersion</a>

Methods:

- <code title="post /v1/skills/{skill_id}/versions">client.Skills.Versions.<a href="https://pkg.go.dev/github.com/anthropics/anthropic-sdk-go/v2#SkillVersionService.New">New</a>(ctx <a href="https://pkg.go.dev/context">context</a>.<a href="https://pkg.go.dev/context#Context">Context</a>, skillID <a href="https://pkg.go.dev/builtin#string">string</a>, params <a href="https://pkg.go.dev/github.com/anthropics/anthropic-sdk-go/v2">anthropic</a>.<a href="https://pkg.go.dev/github.com/anthropics/anthropic-sdk-go/v2#SkillVersionNewParams">SkillVersionNewParams</a>) (\*<a href="https://pkg.go.dev/github.com/anthropics/anthropic-sdk-go/v2">anthropic</a>.<a href="https://pkg.go.dev/github.com/anthropics/anthropic-sdk-go/v2#SkillVersion">SkillVersion</a>, <a href="https://pkg.go.dev/builtin#error">error</a>)</code>
- <code title="get /v1/skills/{skill_id}/versions/{version}">client.Skills.Versions.<a href="https://pkg.go.dev/github.com/anthropics/anthropic-sdk-go/v2#SkillVersionService.Get">Get</a>(ctx <a href="https://pkg.go.dev/context">context</a>.<a href="https://pkg.go.dev/context#Context">Context</a>, version <a href="https://pkg.go.dev/builtin#string">string</a>, params <a href="https://pkg.go.dev/github.com/anthropics/anthropic-sdk-go/v2">anthropic</a>.<a href="https://pkg.go.dev/github.com/anthropics/anthropic-sdk-go/v2#SkillVersionGetParams">SkillVersionGetParams</a>) (\*<a href="https://pkg.go.dev/github.com/anthropics/anthropic-sdk-go/v2">anthropic</a>.<a href="https://pkg.go.dev/github.com/anthropics/anthropic-sdk-go/v2#SkillVersion">SkillVersion</a>, <a href="https://pkg.go.dev/builtin#error">error</a>)</code>
- <code title="get /v1/skills/{skill_id}/versions">client.Skills.Versions.<a href="https://pkg.go.dev/github.com/anthropics/anthropic-sdk-go/v2#SkillVersionService.List">List</a>(ctx <a href="https://pkg.go.dev/context">context</a>.<a href="https://pkg.go.dev/context#Context">Context</a>, skillID <a href="https://pkg.go.dev/builtin#string">string</a>, params <a href="https://pkg.go.dev/github.com/anthropics/anthropic-sdk-go/v2">anthropic</a>.<a href="https://pkg.go.dev/github.com/anthropics/anthropic-sdk-go/v2#SkillVersionListParams">SkillVersionListParams</a>) (\*<a href="https://pkg.go.dev/github.com/anthropics/anthropic-sdk-go/v2/packages/pagination">pagination</a>.<a href="https://pkg.go.dev/github.com/anthropics/anthropic-sdk-go/v2/packages/pagination#PageCursor">PageCursor</a>[<a href="https://pkg.go.dev/github.com/anthropics/anthropic-sdk-go/v2">anthropic</a>.<a href="https://pkg.go.dev/github.com/anthropics/anthropic-sdk-go/v2#SkillVersion">SkillVersion</a>], <a href="https://pkg.go.dev/builtin#error">error</a>)</code>
- <code title="delete /v1/skills/{skill_id}/versions/{version}">client.Skills.Versions.<a href="https://pkg.go.dev/github.com/anthropics/anthropic-sdk-go/v2#SkillVersionService.Delete">Delete</a>(ctx <a href="https://pkg.go.dev/context">context</a>.<a href="https://pkg.go.dev/context#Context">Context</a>, version <a href="https://pkg.go.dev/builtin#string">string</a>, params <a href="https://pkg.go.dev/github.com/anthropics/anthropic-sdk-go/v2">anthropic</a>.<a href="https://pkg.go.dev/github.com/anthropics/anthropic-sdk-go/v2#SkillVersionDeleteParams">SkillVersionDeleteParams</a>) (\*<a href="https://pkg.go.dev/github.com/anthropics/anthropic-sdk-go/v2">anthropic</a>.<a href="https://pkg.go.dev/github.com/anthropics/anthropic-sdk-go/v2#DeletedSkillVersion">DeletedSkillVersion</a>, <a href="https://pkg.go.dev/builtin#error">error</a>)</code>

# UserProfiles

Params Types:

- <a href="https://pkg.go.dev/github.com/anthropics/anthropic-sdk-go/v2">anthropic</a>.<a href="https://pkg.go.dev/github.com/anthropics/anthropic-sdk-go/v2#UserProfileAccessType">UserProfileAccessType</a>
- <a href="https://pkg.go.dev/github.com/anthropics/anthropic-sdk-go/v2">anthropic</a>.<a href="https://pkg.go.dev/github.com/anthropics/anthropic-sdk-go/v2#UserProfileEnforcementStatus">UserProfileEnforcementStatus</a>
- <a href="https://pkg.go.dev/github.com/anthropics/anthropic-sdk-go/v2">anthropic</a>.<a href="https://pkg.go.dev/github.com/anthropics/anthropic-sdk-go/v2#UserProfileExternalUserAccountStatus">UserProfileExternalUserAccountStatus</a>
- <a href="https://pkg.go.dev/github.com/anthropics/anthropic-sdk-go/v2">anthropic</a>.<a href="https://pkg.go.dev/github.com/anthropics/anthropic-sdk-go/v2#UserProfileExternalUserDetailsParams">UserProfileExternalUserDetailsParams</a>
- <a href="https://pkg.go.dev/github.com/anthropics/anthropic-sdk-go/v2">anthropic</a>.<a href="https://pkg.go.dev/github.com/anthropics/anthropic-sdk-go/v2#UserProfileExternalUserEntityType">UserProfileExternalUserEntityType</a>
- <a href="https://pkg.go.dev/github.com/anthropics/anthropic-sdk-go/v2">anthropic</a>.<a href="https://pkg.go.dev/github.com/anthropics/anthropic-sdk-go/v2#UserProfileListOrder">UserProfileListOrder</a>
- <a href="https://pkg.go.dev/github.com/anthropics/anthropic-sdk-go/v2">anthropic</a>.<a href="https://pkg.go.dev/github.com/anthropics/anthropic-sdk-go/v2#UserProfileListOrderBy">UserProfileListOrderBy</a>

Response Types:

- <a href="https://pkg.go.dev/github.com/anthropics/anthropic-sdk-go/v2">anthropic</a>.<a href="https://pkg.go.dev/github.com/anthropics/anthropic-sdk-go/v2#DeletedUserProfile">DeletedUserProfile</a>
- <a href="https://pkg.go.dev/github.com/anthropics/anthropic-sdk-go/v2">anthropic</a>.<a href="https://pkg.go.dev/github.com/anthropics/anthropic-sdk-go/v2#UserProfile">UserProfile</a>
- <a href="https://pkg.go.dev/github.com/anthropics/anthropic-sdk-go/v2">anthropic</a>.<a href="https://pkg.go.dev/github.com/anthropics/anthropic-sdk-go/v2#UserProfileAccessType">UserProfileAccessType</a>
- <a href="https://pkg.go.dev/github.com/anthropics/anthropic-sdk-go/v2">anthropic</a>.<a href="https://pkg.go.dev/github.com/anthropics/anthropic-sdk-go/v2#UserProfileBillingNotAuthorizedErrorDetails">UserProfileBillingNotAuthorizedErrorDetails</a>
- <a href="https://pkg.go.dev/github.com/anthropics/anthropic-sdk-go/v2">anthropic</a>.<a href="https://pkg.go.dev/github.com/anthropics/anthropic-sdk-go/v2#UserProfileCyberProgram">UserProfileCyberProgram</a>
- <a href="https://pkg.go.dev/github.com/anthropics/anthropic-sdk-go/v2">anthropic</a>.<a href="https://pkg.go.dev/github.com/anthropics/anthropic-sdk-go/v2#UserProfileCyberRequirements">UserProfileCyberRequirements</a>
- <a href="https://pkg.go.dev/github.com/anthropics/anthropic-sdk-go/v2">anthropic</a>.<a href="https://pkg.go.dev/github.com/anthropics/anthropic-sdk-go/v2#UserProfileCyberTier">UserProfileCyberTier</a>
- <a href="https://pkg.go.dev/github.com/anthropics/anthropic-sdk-go/v2">anthropic</a>.<a href="https://pkg.go.dev/github.com/anthropics/anthropic-sdk-go/v2#UserProfileEfsFeature">UserProfileEfsFeature</a>
- <a href="https://pkg.go.dev/github.com/anthropics/anthropic-sdk-go/v2">anthropic</a>.<a href="https://pkg.go.dev/github.com/anthropics/anthropic-sdk-go/v2#UserProfileEfsProgram">UserProfileEfsProgram</a>
- <a href="https://pkg.go.dev/github.com/anthropics/anthropic-sdk-go/v2">anthropic</a>.<a href="https://pkg.go.dev/github.com/anthropics/anthropic-sdk-go/v2#UserProfileEnforcementActionUnion">UserProfileEnforcementActionUnion</a>
- <a href="https://pkg.go.dev/github.com/anthropics/anthropic-sdk-go/v2">anthropic</a>.<a href="https://pkg.go.dev/github.com/anthropics/anthropic-sdk-go/v2#UserProfileEnforcementActionBan">UserProfileEnforcementActionBan</a>
- <a href="https://pkg.go.dev/github.com/anthropics/anthropic-sdk-go/v2">anthropic</a>.<a href="https://pkg.go.dev/github.com/anthropics/anthropic-sdk-go/v2#UserProfileEnforcementActionNextStep">UserProfileEnforcementActionNextStep</a>
- <a href="https://pkg.go.dev/github.com/anthropics/anthropic-sdk-go/v2">anthropic</a>.<a href="https://pkg.go.dev/github.com/anthropics/anthropic-sdk-go/v2#UserProfileEnforcementActionReason">UserProfileEnforcementActionReason</a>
- <a href="https://pkg.go.dev/github.com/anthropics/anthropic-sdk-go/v2">anthropic</a>.<a href="https://pkg.go.dev/github.com/anthropics/anthropic-sdk-go/v2#UserProfileEnforcementActionRestriction">UserProfileEnforcementActionRestriction</a>
- <a href="https://pkg.go.dev/github.com/anthropics/anthropic-sdk-go/v2">anthropic</a>.<a href="https://pkg.go.dev/github.com/anthropics/anthropic-sdk-go/v2#UserProfileEnforcementStatus">UserProfileEnforcementStatus</a>
- <a href="https://pkg.go.dev/github.com/anthropics/anthropic-sdk-go/v2">anthropic</a>.<a href="https://pkg.go.dev/github.com/anthropics/anthropic-sdk-go/v2#UserProfileExternalUserAccountStatus">UserProfileExternalUserAccountStatus</a>
- <a href="https://pkg.go.dev/github.com/anthropics/anthropic-sdk-go/v2">anthropic</a>.<a href="https://pkg.go.dev/github.com/anthropics/anthropic-sdk-go/v2#UserProfileExternalUserDetails">UserProfileExternalUserDetails</a>
- <a href="https://pkg.go.dev/github.com/anthropics/anthropic-sdk-go/v2">anthropic</a>.<a href="https://pkg.go.dev/github.com/anthropics/anthropic-sdk-go/v2#UserProfileExternalUserEntityType">UserProfileExternalUserEntityType</a>
- <a href="https://pkg.go.dev/github.com/anthropics/anthropic-sdk-go/v2">anthropic</a>.<a href="https://pkg.go.dev/github.com/anthropics/anthropic-sdk-go/v2#UserProfileNotBillableErrorDetails">UserProfileNotBillableErrorDetails</a>
- <a href="https://pkg.go.dev/github.com/anthropics/anthropic-sdk-go/v2">anthropic</a>.<a href="https://pkg.go.dev/github.com/anthropics/anthropic-sdk-go/v2#UserProfileNotFoundErrorDetails">UserProfileNotFoundErrorDetails</a>
- <a href="https://pkg.go.dev/github.com/anthropics/anthropic-sdk-go/v2">anthropic</a>.<a href="https://pkg.go.dev/github.com/anthropics/anthropic-sdk-go/v2#UserProfileProgramStatus">UserProfileProgramStatus</a>
- <a href="https://pkg.go.dev/github.com/anthropics/anthropic-sdk-go/v2">anthropic</a>.<a href="https://pkg.go.dev/github.com/anthropics/anthropic-sdk-go/v2#UserProfilePrograms">UserProfilePrograms</a>
- <a href="https://pkg.go.dev/github.com/anthropics/anthropic-sdk-go/v2">anthropic</a>.<a href="https://pkg.go.dev/github.com/anthropics/anthropic-sdk-go/v2#UserProfileRequiredErrorDetails">UserProfileRequiredErrorDetails</a>

Methods:

- <code title="post /v1/user_profiles">client.UserProfiles.<a href="https://pkg.go.dev/github.com/anthropics/anthropic-sdk-go/v2#UserProfileService.New">New</a>(ctx <a href="https://pkg.go.dev/context">context</a>.<a href="https://pkg.go.dev/context#Context">Context</a>, params <a href="https://pkg.go.dev/github.com/anthropics/anthropic-sdk-go/v2">anthropic</a>.<a href="https://pkg.go.dev/github.com/anthropics/anthropic-sdk-go/v2#UserProfileNewParams">UserProfileNewParams</a>) (\*<a href="https://pkg.go.dev/github.com/anthropics/anthropic-sdk-go/v2">anthropic</a>.<a href="https://pkg.go.dev/github.com/anthropics/anthropic-sdk-go/v2#UserProfile">UserProfile</a>, <a href="https://pkg.go.dev/builtin#error">error</a>)</code>
- <code title="get /v1/user_profiles/{user_profile_id}">client.UserProfiles.<a href="https://pkg.go.dev/github.com/anthropics/anthropic-sdk-go/v2#UserProfileService.Get">Get</a>(ctx <a href="https://pkg.go.dev/context">context</a>.<a href="https://pkg.go.dev/context#Context">Context</a>, userProfileID <a href="https://pkg.go.dev/builtin#string">string</a>, query <a href="https://pkg.go.dev/github.com/anthropics/anthropic-sdk-go/v2">anthropic</a>.<a href="https://pkg.go.dev/github.com/anthropics/anthropic-sdk-go/v2#UserProfileGetParams">UserProfileGetParams</a>) (\*<a href="https://pkg.go.dev/github.com/anthropics/anthropic-sdk-go/v2">anthropic</a>.<a href="https://pkg.go.dev/github.com/anthropics/anthropic-sdk-go/v2#UserProfile">UserProfile</a>, <a href="https://pkg.go.dev/builtin#error">error</a>)</code>
- <code title="post /v1/user_profiles/{user_profile_id}">client.UserProfiles.<a href="https://pkg.go.dev/github.com/anthropics/anthropic-sdk-go/v2#UserProfileService.Update">Update</a>(ctx <a href="https://pkg.go.dev/context">context</a>.<a href="https://pkg.go.dev/context#Context">Context</a>, userProfileID <a href="https://pkg.go.dev/builtin#string">string</a>, params <a href="https://pkg.go.dev/github.com/anthropics/anthropic-sdk-go/v2">anthropic</a>.<a href="https://pkg.go.dev/github.com/anthropics/anthropic-sdk-go/v2#UserProfileUpdateParams">UserProfileUpdateParams</a>) (\*<a href="https://pkg.go.dev/github.com/anthropics/anthropic-sdk-go/v2">anthropic</a>.<a href="https://pkg.go.dev/github.com/anthropics/anthropic-sdk-go/v2#UserProfile">UserProfile</a>, <a href="https://pkg.go.dev/builtin#error">error</a>)</code>
- <code title="get /v1/user_profiles">client.UserProfiles.<a href="https://pkg.go.dev/github.com/anthropics/anthropic-sdk-go/v2#UserProfileService.List">List</a>(ctx <a href="https://pkg.go.dev/context">context</a>.<a href="https://pkg.go.dev/context#Context">Context</a>, params <a href="https://pkg.go.dev/github.com/anthropics/anthropic-sdk-go/v2">anthropic</a>.<a href="https://pkg.go.dev/github.com/anthropics/anthropic-sdk-go/v2#UserProfileListParams">UserProfileListParams</a>) (\*<a href="https://pkg.go.dev/github.com/anthropics/anthropic-sdk-go/v2/packages/pagination">pagination</a>.<a href="https://pkg.go.dev/github.com/anthropics/anthropic-sdk-go/v2/packages/pagination#PageCursor">PageCursor</a>[<a href="https://pkg.go.dev/github.com/anthropics/anthropic-sdk-go/v2">anthropic</a>.<a href="https://pkg.go.dev/github.com/anthropics/anthropic-sdk-go/v2#UserProfile">UserProfile</a>], <a href="https://pkg.go.dev/builtin#error">error</a>)</code>
- <code title="delete /v1/user_profiles/{user_profile_id}">client.UserProfiles.<a href="https://pkg.go.dev/github.com/anthropics/anthropic-sdk-go/v2#UserProfileService.Delete">Delete</a>(ctx <a href="https://pkg.go.dev/context">context</a>.<a href="https://pkg.go.dev/context#Context">Context</a>, userProfileID <a href="https://pkg.go.dev/builtin#string">string</a>, body <a href="https://pkg.go.dev/github.com/anthropics/anthropic-sdk-go/v2">anthropic</a>.<a href="https://pkg.go.dev/github.com/anthropics/anthropic-sdk-go/v2#UserProfileDeleteParams">UserProfileDeleteParams</a>) (\*<a href="https://pkg.go.dev/github.com/anthropics/anthropic-sdk-go/v2">anthropic</a>.<a href="https://pkg.go.dev/github.com/anthropics/anthropic-sdk-go/v2#DeletedUserProfile">DeletedUserProfile</a>, <a href="https://pkg.go.dev/builtin#error">error</a>)</code>

## ActionURLs

Params Types:

- <a href="https://pkg.go.dev/github.com/anthropics/anthropic-sdk-go/v2">anthropic</a>.<a href="https://pkg.go.dev/github.com/anthropics/anthropic-sdk-go/v2#UserProfileActionUnionParam">UserProfileActionUnionParam</a>
- <a href="https://pkg.go.dev/github.com/anthropics/anthropic-sdk-go/v2">anthropic</a>.<a href="https://pkg.go.dev/github.com/anthropics/anthropic-sdk-go/v2#UserProfileEnrollEndUserActionParam">UserProfileEnrollEndUserActionParam</a>

Response Types:

- <a href="https://pkg.go.dev/github.com/anthropics/anthropic-sdk-go/v2">anthropic</a>.<a href="https://pkg.go.dev/github.com/anthropics/anthropic-sdk-go/v2#UserProfileActionURL">UserProfileActionURL</a>

Methods:

- <code title="post /v1/user_profiles/{user_profile_id}/action_urls">client.UserProfiles.ActionURLs.<a href="https://pkg.go.dev/github.com/anthropics/anthropic-sdk-go/v2#UserProfileActionURLService.New">New</a>(ctx <a href="https://pkg.go.dev/context">context</a>.<a href="https://pkg.go.dev/context#Context">Context</a>, userProfileID <a href="https://pkg.go.dev/builtin#string">string</a>, params <a href="https://pkg.go.dev/github.com/anthropics/anthropic-sdk-go/v2">anthropic</a>.<a href="https://pkg.go.dev/github.com/anthropics/anthropic-sdk-go/v2#UserProfileActionURLNewParams">UserProfileActionURLNewParams</a>) (\*<a href="https://pkg.go.dev/github.com/anthropics/anthropic-sdk-go/v2">anthropic</a>.<a href="https://pkg.go.dev/github.com/anthropics/anthropic-sdk-go/v2#UserProfileActionURL">UserProfileActionURL</a>, <a href="https://pkg.go.dev/builtin#error">error</a>)</code>

# Organization

Response Types:

- <a href="https://pkg.go.dev/github.com/anthropics/anthropic-sdk-go/v2">anthropic</a>.<a href="https://pkg.go.dev/github.com/anthropics/anthropic-sdk-go/v2#APIKeyRequesterUnconfirmedErrorDetails">APIKeyRequesterUnconfirmedErrorDetails</a>
- <a href="https://pkg.go.dev/github.com/anthropics/anthropic-sdk-go/v2">anthropic</a>.<a href="https://pkg.go.dev/github.com/anthropics/anthropic-sdk-go/v2#ChangeOutcomeUnknownErrorDetails">ChangeOutcomeUnknownErrorDetails</a>
- <a href="https://pkg.go.dev/github.com/anthropics/anthropic-sdk-go/v2">anthropic</a>.<a href="https://pkg.go.dev/github.com/anthropics/anthropic-sdk-go/v2#ConcurrentMembershipChangeErrorDetails">ConcurrentMembershipChangeErrorDetails</a>
- <a href="https://pkg.go.dev/github.com/anthropics/anthropic-sdk-go/v2">anthropic</a>.<a href="https://pkg.go.dev/github.com/anthropics/anthropic-sdk-go/v2#OrgMemberLimitExceededErrorDetails">OrgMemberLimitExceededErrorDetails</a>
- <a href="https://pkg.go.dev/github.com/anthropics/anthropic-sdk-go/v2">anthropic</a>.<a href="https://pkg.go.dev/github.com/anthropics/anthropic-sdk-go/v2#OrganizationInfo">OrganizationInfo</a>
- <a href="https://pkg.go.dev/github.com/anthropics/anthropic-sdk-go/v2">anthropic</a>.<a href="https://pkg.go.dev/github.com/anthropics/anthropic-sdk-go/v2#OrganizationRole">OrganizationRole</a>
- <a href="https://pkg.go.dev/github.com/anthropics/anthropic-sdk-go/v2">anthropic</a>.<a href="https://pkg.go.dev/github.com/anthropics/anthropic-sdk-go/v2#RBACRoleNotFoundErrorDetails">RBACRoleNotFoundErrorDetails</a>

Methods:

- <code title="get /v1/organizations/me">client.Organization.<a href="https://pkg.go.dev/github.com/anthropics/anthropic-sdk-go/v2#OrganizationService.Get">Get</a>(ctx <a href="https://pkg.go.dev/context">context</a>.<a href="https://pkg.go.dev/context#Context">Context</a>) (\*<a href="https://pkg.go.dev/github.com/anthropics/anthropic-sdk-go/v2">anthropic</a>.<a href="https://pkg.go.dev/github.com/anthropics/anthropic-sdk-go/v2#OrganizationInfo">OrganizationInfo</a>, <a href="https://pkg.go.dev/builtin#error">error</a>)</code>

## APIKeys

Params Types:

- <a href="https://pkg.go.dev/github.com/anthropics/anthropic-sdk-go/v2">anthropic</a>.<a href="https://pkg.go.dev/github.com/anthropics/anthropic-sdk-go/v2#APIKeyType">APIKeyType</a>

Response Types:

- <a href="https://pkg.go.dev/github.com/anthropics/anthropic-sdk-go/v2">anthropic</a>.<a href="https://pkg.go.dev/github.com/anthropics/anthropic-sdk-go/v2#APIKey">APIKey</a>
- <a href="https://pkg.go.dev/github.com/anthropics/anthropic-sdk-go/v2">anthropic</a>.<a href="https://pkg.go.dev/github.com/anthropics/anthropic-sdk-go/v2#APIKeyCreatedBy">APIKeyCreatedBy</a>
- <a href="https://pkg.go.dev/github.com/anthropics/anthropic-sdk-go/v2">anthropic</a>.<a href="https://pkg.go.dev/github.com/anthropics/anthropic-sdk-go/v2#APIKeyOrganizationScope">APIKeyOrganizationScope</a>
- <a href="https://pkg.go.dev/github.com/anthropics/anthropic-sdk-go/v2">anthropic</a>.<a href="https://pkg.go.dev/github.com/anthropics/anthropic-sdk-go/v2#APIKeyServiceAccountActor">APIKeyServiceAccountActor</a>
- <a href="https://pkg.go.dev/github.com/anthropics/anthropic-sdk-go/v2">anthropic</a>.<a href="https://pkg.go.dev/github.com/anthropics/anthropic-sdk-go/v2#APIKeyType">APIKeyType</a>
- <a href="https://pkg.go.dev/github.com/anthropics/anthropic-sdk-go/v2">anthropic</a>.<a href="https://pkg.go.dev/github.com/anthropics/anthropic-sdk-go/v2#APIKeyUserActor">APIKeyUserActor</a>
- <a href="https://pkg.go.dev/github.com/anthropics/anthropic-sdk-go/v2">anthropic</a>.<a href="https://pkg.go.dev/github.com/anthropics/anthropic-sdk-go/v2#APIKeyWorkspaceScope">APIKeyWorkspaceScope</a>
- <a href="https://pkg.go.dev/github.com/anthropics/anthropic-sdk-go/v2">anthropic</a>.<a href="https://pkg.go.dev/github.com/anthropics/anthropic-sdk-go/v2#OrgAPIKeyLimitExceededErrorDetails">OrgAPIKeyLimitExceededErrorDetails</a>
- <a href="https://pkg.go.dev/github.com/anthropics/anthropic-sdk-go/v2">anthropic</a>.<a href="https://pkg.go.dev/github.com/anthropics/anthropic-sdk-go/v2#WorkspaceAPIKeyLimitExceededErrorDetails">WorkspaceAPIKeyLimitExceededErrorDetails</a>

Methods:

- <code title="get /v1/organizations/api_keys/{api_key_id}">client.Organization.APIKeys.<a href="https://pkg.go.dev/github.com/anthropics/anthropic-sdk-go/v2#OrganizationAPIKeyService.Get">Get</a>(ctx <a href="https://pkg.go.dev/context">context</a>.<a href="https://pkg.go.dev/context#Context">Context</a>, apiKeyID <a href="https://pkg.go.dev/builtin#string">string</a>) (\*<a href="https://pkg.go.dev/github.com/anthropics/anthropic-sdk-go/v2">anthropic</a>.<a href="https://pkg.go.dev/github.com/anthropics/anthropic-sdk-go/v2#APIKey">APIKey</a>, <a href="https://pkg.go.dev/builtin#error">error</a>)</code>
- <code title="post /v1/organizations/api_keys/{api_key_id}">client.Organization.APIKeys.<a href="https://pkg.go.dev/github.com/anthropics/anthropic-sdk-go/v2#OrganizationAPIKeyService.Update">Update</a>(ctx <a href="https://pkg.go.dev/context">context</a>.<a href="https://pkg.go.dev/context#Context">Context</a>, apiKeyID <a href="https://pkg.go.dev/builtin#string">string</a>, body <a href="https://pkg.go.dev/github.com/anthropics/anthropic-sdk-go/v2">anthropic</a>.<a href="https://pkg.go.dev/github.com/anthropics/anthropic-sdk-go/v2#OrganizationAPIKeyUpdateParams">OrganizationAPIKeyUpdateParams</a>) (\*<a href="https://pkg.go.dev/github.com/anthropics/anthropic-sdk-go/v2">anthropic</a>.<a href="https://pkg.go.dev/github.com/anthropics/anthropic-sdk-go/v2#APIKey">APIKey</a>, <a href="https://pkg.go.dev/builtin#error">error</a>)</code>
- <code title="get /v1/organizations/api_keys">client.Organization.APIKeys.<a href="https://pkg.go.dev/github.com/anthropics/anthropic-sdk-go/v2#OrganizationAPIKeyService.List">List</a>(ctx <a href="https://pkg.go.dev/context">context</a>.<a href="https://pkg.go.dev/context#Context">Context</a>, query <a href="https://pkg.go.dev/github.com/anthropics/anthropic-sdk-go/v2">anthropic</a>.<a href="https://pkg.go.dev/github.com/anthropics/anthropic-sdk-go/v2#OrganizationAPIKeyListParams">OrganizationAPIKeyListParams</a>) (\*<a href="https://pkg.go.dev/github.com/anthropics/anthropic-sdk-go/v2/packages/pagination">pagination</a>.<a href="https://pkg.go.dev/github.com/anthropics/anthropic-sdk-go/v2/packages/pagination#Page">Page</a>[<a href="https://pkg.go.dev/github.com/anthropics/anthropic-sdk-go/v2">anthropic</a>.<a href="https://pkg.go.dev/github.com/anthropics/anthropic-sdk-go/v2#APIKey">APIKey</a>], <a href="https://pkg.go.dev/builtin#error">error</a>)</code>

## ExternalKeys

Params Types:

- <a href="https://pkg.go.dev/github.com/anthropics/anthropic-sdk-go/v2">anthropic</a>.<a href="https://pkg.go.dev/github.com/anthropics/anthropic-sdk-go/v2#AWSExternalKeyConfigParam">AWSExternalKeyConfigParam</a>
- <a href="https://pkg.go.dev/github.com/anthropics/anthropic-sdk-go/v2">anthropic</a>.<a href="https://pkg.go.dev/github.com/anthropics/anthropic-sdk-go/v2#AzureExternalKeyConfigParam">AzureExternalKeyConfigParam</a>
- <a href="https://pkg.go.dev/github.com/anthropics/anthropic-sdk-go/v2">anthropic</a>.<a href="https://pkg.go.dev/github.com/anthropics/anthropic-sdk-go/v2#GCPExternalKeyConfigParam">GCPExternalKeyConfigParam</a>

Response Types:

- <a href="https://pkg.go.dev/github.com/anthropics/anthropic-sdk-go/v2">anthropic</a>.<a href="https://pkg.go.dev/github.com/anthropics/anthropic-sdk-go/v2#AWSExternalKeyConfig">AWSExternalKeyConfig</a>
- <a href="https://pkg.go.dev/github.com/anthropics/anthropic-sdk-go/v2">anthropic</a>.<a href="https://pkg.go.dev/github.com/anthropics/anthropic-sdk-go/v2#AzureExternalKeyConfig">AzureExternalKeyConfig</a>
- <a href="https://pkg.go.dev/github.com/anthropics/anthropic-sdk-go/v2">anthropic</a>.<a href="https://pkg.go.dev/github.com/anthropics/anthropic-sdk-go/v2#ExternalKey">ExternalKey</a>
- <a href="https://pkg.go.dev/github.com/anthropics/anthropic-sdk-go/v2">anthropic</a>.<a href="https://pkg.go.dev/github.com/anthropics/anthropic-sdk-go/v2#ExternalKeyAttachedAttachment">ExternalKeyAttachedAttachment</a>
- <a href="https://pkg.go.dev/github.com/anthropics/anthropic-sdk-go/v2">anthropic</a>.<a href="https://pkg.go.dev/github.com/anthropics/anthropic-sdk-go/v2#ExternalKeyChangedErrorDetails">ExternalKeyChangedErrorDetails</a>
- <a href="https://pkg.go.dev/github.com/anthropics/anthropic-sdk-go/v2">anthropic</a>.<a href="https://pkg.go.dev/github.com/anthropics/anthropic-sdk-go/v2#ExternalKeyInWorkspacePolicyErrorDetails">ExternalKeyInWorkspacePolicyErrorDetails</a>
- <a href="https://pkg.go.dev/github.com/anthropics/anthropic-sdk-go/v2">anthropic</a>.<a href="https://pkg.go.dev/github.com/anthropics/anthropic-sdk-go/v2#ExternalKeyUnattachedAttachment">ExternalKeyUnattachedAttachment</a>
- <a href="https://pkg.go.dev/github.com/anthropics/anthropic-sdk-go/v2">anthropic</a>.<a href="https://pkg.go.dev/github.com/anthropics/anthropic-sdk-go/v2#ExternalKeyValidationFailedErrorDetails">ExternalKeyValidationFailedErrorDetails</a>
- <a href="https://pkg.go.dev/github.com/anthropics/anthropic-sdk-go/v2">anthropic</a>.<a href="https://pkg.go.dev/github.com/anthropics/anthropic-sdk-go/v2#ExternalKeyValidationTimedOutErrorDetails">ExternalKeyValidationTimedOutErrorDetails</a>
- <a href="https://pkg.go.dev/github.com/anthropics/anthropic-sdk-go/v2">anthropic</a>.<a href="https://pkg.go.dev/github.com/anthropics/anthropic-sdk-go/v2#GCPExternalKeyConfig">GCPExternalKeyConfig</a>
- <a href="https://pkg.go.dev/github.com/anthropics/anthropic-sdk-go/v2">anthropic</a>.<a href="https://pkg.go.dev/github.com/anthropics/anthropic-sdk-go/v2#OrganizationExternalKeyDeleteResponse">OrganizationExternalKeyDeleteResponse</a>
- <a href="https://pkg.go.dev/github.com/anthropics/anthropic-sdk-go/v2">anthropic</a>.<a href="https://pkg.go.dev/github.com/anthropics/anthropic-sdk-go/v2#OrganizationExternalKeyValidateResponse">OrganizationExternalKeyValidateResponse</a>

Methods:

- <code title="post /v1/organizations/external_keys">client.Organization.ExternalKeys.<a href="https://pkg.go.dev/github.com/anthropics/anthropic-sdk-go/v2#OrganizationExternalKeyService.New">New</a>(ctx <a href="https://pkg.go.dev/context">context</a>.<a href="https://pkg.go.dev/context#Context">Context</a>, body <a href="https://pkg.go.dev/github.com/anthropics/anthropic-sdk-go/v2">anthropic</a>.<a href="https://pkg.go.dev/github.com/anthropics/anthropic-sdk-go/v2#OrganizationExternalKeyNewParams">OrganizationExternalKeyNewParams</a>) (\*<a href="https://pkg.go.dev/github.com/anthropics/anthropic-sdk-go/v2">anthropic</a>.<a href="https://pkg.go.dev/github.com/anthropics/anthropic-sdk-go/v2#ExternalKey">ExternalKey</a>, <a href="https://pkg.go.dev/builtin#error">error</a>)</code>
- <code title="get /v1/organizations/external_keys/{external_key_id}">client.Organization.ExternalKeys.<a href="https://pkg.go.dev/github.com/anthropics/anthropic-sdk-go/v2#OrganizationExternalKeyService.Get">Get</a>(ctx <a href="https://pkg.go.dev/context">context</a>.<a href="https://pkg.go.dev/context#Context">Context</a>, externalKeyID <a href="https://pkg.go.dev/builtin#string">string</a>) (\*<a href="https://pkg.go.dev/github.com/anthropics/anthropic-sdk-go/v2">anthropic</a>.<a href="https://pkg.go.dev/github.com/anthropics/anthropic-sdk-go/v2#ExternalKey">ExternalKey</a>, <a href="https://pkg.go.dev/builtin#error">error</a>)</code>
- <code title="post /v1/organizations/external_keys/{external_key_id}">client.Organization.ExternalKeys.<a href="https://pkg.go.dev/github.com/anthropics/anthropic-sdk-go/v2#OrganizationExternalKeyService.Update">Update</a>(ctx <a href="https://pkg.go.dev/context">context</a>.<a href="https://pkg.go.dev/context#Context">Context</a>, externalKeyID <a href="https://pkg.go.dev/builtin#string">string</a>, body <a href="https://pkg.go.dev/github.com/anthropics/anthropic-sdk-go/v2">anthropic</a>.<a href="https://pkg.go.dev/github.com/anthropics/anthropic-sdk-go/v2#OrganizationExternalKeyUpdateParams">OrganizationExternalKeyUpdateParams</a>) (\*<a href="https://pkg.go.dev/github.com/anthropics/anthropic-sdk-go/v2">anthropic</a>.<a href="https://pkg.go.dev/github.com/anthropics/anthropic-sdk-go/v2#ExternalKey">ExternalKey</a>, <a href="https://pkg.go.dev/builtin#error">error</a>)</code>
- <code title="get /v1/organizations/external_keys">client.Organization.ExternalKeys.<a href="https://pkg.go.dev/github.com/anthropics/anthropic-sdk-go/v2#OrganizationExternalKeyService.List">List</a>(ctx <a href="https://pkg.go.dev/context">context</a>.<a href="https://pkg.go.dev/context#Context">Context</a>, query <a href="https://pkg.go.dev/github.com/anthropics/anthropic-sdk-go/v2">anthropic</a>.<a href="https://pkg.go.dev/github.com/anthropics/anthropic-sdk-go/v2#OrganizationExternalKeyListParams">OrganizationExternalKeyListParams</a>) (\*<a href="https://pkg.go.dev/github.com/anthropics/anthropic-sdk-go/v2/packages/pagination">pagination</a>.<a href="https://pkg.go.dev/github.com/anthropics/anthropic-sdk-go/v2/packages/pagination#PageCursor">PageCursor</a>[<a href="https://pkg.go.dev/github.com/anthropics/anthropic-sdk-go/v2">anthropic</a>.<a href="https://pkg.go.dev/github.com/anthropics/anthropic-sdk-go/v2#ExternalKey">ExternalKey</a>], <a href="https://pkg.go.dev/builtin#error">error</a>)</code>
- <code title="delete /v1/organizations/external_keys/{external_key_id}">client.Organization.ExternalKeys.<a href="https://pkg.go.dev/github.com/anthropics/anthropic-sdk-go/v2#OrganizationExternalKeyService.Delete">Delete</a>(ctx <a href="https://pkg.go.dev/context">context</a>.<a href="https://pkg.go.dev/context#Context">Context</a>, externalKeyID <a href="https://pkg.go.dev/builtin#string">string</a>) (\*<a href="https://pkg.go.dev/github.com/anthropics/anthropic-sdk-go/v2">anthropic</a>.<a href="https://pkg.go.dev/github.com/anthropics/anthropic-sdk-go/v2#OrganizationExternalKeyDeleteResponse">OrganizationExternalKeyDeleteResponse</a>, <a href="https://pkg.go.dev/builtin#error">error</a>)</code>
- <code title="post /v1/organizations/external_keys/{external_key_id}/validate">client.Organization.ExternalKeys.<a href="https://pkg.go.dev/github.com/anthropics/anthropic-sdk-go/v2#OrganizationExternalKeyService.Validate">Validate</a>(ctx <a href="https://pkg.go.dev/context">context</a>.<a href="https://pkg.go.dev/context#Context">Context</a>, externalKeyID <a href="https://pkg.go.dev/builtin#string">string</a>) (\*<a href="https://pkg.go.dev/github.com/anthropics/anthropic-sdk-go/v2">anthropic</a>.<a href="https://pkg.go.dev/github.com/anthropics/anthropic-sdk-go/v2#OrganizationExternalKeyValidateResponse">OrganizationExternalKeyValidateResponse</a>, <a href="https://pkg.go.dev/builtin#error">error</a>)</code>

## Federation

### Issuers

Params Types:

- <a href="https://pkg.go.dev/github.com/anthropics/anthropic-sdk-go/v2">anthropic</a>.<a href="https://pkg.go.dev/github.com/anthropics/anthropic-sdk-go/v2#JWKSDiscoveryParam">JWKSDiscoveryParam</a>
- <a href="https://pkg.go.dev/github.com/anthropics/anthropic-sdk-go/v2">anthropic</a>.<a href="https://pkg.go.dev/github.com/anthropics/anthropic-sdk-go/v2#JWKSExplicitURLParam">JWKSExplicitURLParam</a>
- <a href="https://pkg.go.dev/github.com/anthropics/anthropic-sdk-go/v2">anthropic</a>.<a href="https://pkg.go.dev/github.com/anthropics/anthropic-sdk-go/v2#JWKSInlineParam">JWKSInlineParam</a>

Response Types:

- <a href="https://pkg.go.dev/github.com/anthropics/anthropic-sdk-go/v2">anthropic</a>.<a href="https://pkg.go.dev/github.com/anthropics/anthropic-sdk-go/v2#FederationIssuer">FederationIssuer</a>
- <a href="https://pkg.go.dev/github.com/anthropics/anthropic-sdk-go/v2">anthropic</a>.<a href="https://pkg.go.dev/github.com/anthropics/anthropic-sdk-go/v2#FederationIssuerPollStatus">FederationIssuerPollStatus</a>
- <a href="https://pkg.go.dev/github.com/anthropics/anthropic-sdk-go/v2">anthropic</a>.<a href="https://pkg.go.dev/github.com/anthropics/anthropic-sdk-go/v2#JWKSDiscovery">JWKSDiscovery</a>
- <a href="https://pkg.go.dev/github.com/anthropics/anthropic-sdk-go/v2">anthropic</a>.<a href="https://pkg.go.dev/github.com/anthropics/anthropic-sdk-go/v2#JWKSExplicitURL">JWKSExplicitURL</a>
- <a href="https://pkg.go.dev/github.com/anthropics/anthropic-sdk-go/v2">anthropic</a>.<a href="https://pkg.go.dev/github.com/anthropics/anthropic-sdk-go/v2#JWKSInline">JWKSInline</a>

Methods:

- <code title="post /v1/organizations/federation_issuers">client.Organization.Federation.Issuers.<a href="https://pkg.go.dev/github.com/anthropics/anthropic-sdk-go/v2#OrganizationFederationIssuerService.New">New</a>(ctx <a href="https://pkg.go.dev/context">context</a>.<a href="https://pkg.go.dev/context#Context">Context</a>, body <a href="https://pkg.go.dev/github.com/anthropics/anthropic-sdk-go/v2">anthropic</a>.<a href="https://pkg.go.dev/github.com/anthropics/anthropic-sdk-go/v2#OrganizationFederationIssuerNewParams">OrganizationFederationIssuerNewParams</a>) (\*<a href="https://pkg.go.dev/github.com/anthropics/anthropic-sdk-go/v2">anthropic</a>.<a href="https://pkg.go.dev/github.com/anthropics/anthropic-sdk-go/v2#FederationIssuer">FederationIssuer</a>, <a href="https://pkg.go.dev/builtin#error">error</a>)</code>
- <code title="get /v1/organizations/federation_issuers/{federation_issuer_id}">client.Organization.Federation.Issuers.<a href="https://pkg.go.dev/github.com/anthropics/anthropic-sdk-go/v2#OrganizationFederationIssuerService.Get">Get</a>(ctx <a href="https://pkg.go.dev/context">context</a>.<a href="https://pkg.go.dev/context#Context">Context</a>, federationIssuerID <a href="https://pkg.go.dev/builtin#string">string</a>) (\*<a href="https://pkg.go.dev/github.com/anthropics/anthropic-sdk-go/v2">anthropic</a>.<a href="https://pkg.go.dev/github.com/anthropics/anthropic-sdk-go/v2#FederationIssuer">FederationIssuer</a>, <a href="https://pkg.go.dev/builtin#error">error</a>)</code>
- <code title="post /v1/organizations/federation_issuers/{federation_issuer_id}">client.Organization.Federation.Issuers.<a href="https://pkg.go.dev/github.com/anthropics/anthropic-sdk-go/v2#OrganizationFederationIssuerService.Update">Update</a>(ctx <a href="https://pkg.go.dev/context">context</a>.<a href="https://pkg.go.dev/context#Context">Context</a>, federationIssuerID <a href="https://pkg.go.dev/builtin#string">string</a>, body <a href="https://pkg.go.dev/github.com/anthropics/anthropic-sdk-go/v2">anthropic</a>.<a href="https://pkg.go.dev/github.com/anthropics/anthropic-sdk-go/v2#OrganizationFederationIssuerUpdateParams">OrganizationFederationIssuerUpdateParams</a>) (\*<a href="https://pkg.go.dev/github.com/anthropics/anthropic-sdk-go/v2">anthropic</a>.<a href="https://pkg.go.dev/github.com/anthropics/anthropic-sdk-go/v2#FederationIssuer">FederationIssuer</a>, <a href="https://pkg.go.dev/builtin#error">error</a>)</code>
- <code title="get /v1/organizations/federation_issuers">client.Organization.Federation.Issuers.<a href="https://pkg.go.dev/github.com/anthropics/anthropic-sdk-go/v2#OrganizationFederationIssuerService.List">List</a>(ctx <a href="https://pkg.go.dev/context">context</a>.<a href="https://pkg.go.dev/context#Context">Context</a>, query <a href="https://pkg.go.dev/github.com/anthropics/anthropic-sdk-go/v2">anthropic</a>.<a href="https://pkg.go.dev/github.com/anthropics/anthropic-sdk-go/v2#OrganizationFederationIssuerListParams">OrganizationFederationIssuerListParams</a>) (\*<a href="https://pkg.go.dev/github.com/anthropics/anthropic-sdk-go/v2/packages/pagination">pagination</a>.<a href="https://pkg.go.dev/github.com/anthropics/anthropic-sdk-go/v2/packages/pagination#PageCursor">PageCursor</a>[<a href="https://pkg.go.dev/github.com/anthropics/anthropic-sdk-go/v2">anthropic</a>.<a href="https://pkg.go.dev/github.com/anthropics/anthropic-sdk-go/v2#FederationIssuer">FederationIssuer</a>], <a href="https://pkg.go.dev/builtin#error">error</a>)</code>
- <code title="post /v1/organizations/federation_issuers/{federation_issuer_id}/archive">client.Organization.Federation.Issuers.<a href="https://pkg.go.dev/github.com/anthropics/anthropic-sdk-go/v2#OrganizationFederationIssuerService.Archive">Archive</a>(ctx <a href="https://pkg.go.dev/context">context</a>.<a href="https://pkg.go.dev/context#Context">Context</a>, federationIssuerID <a href="https://pkg.go.dev/builtin#string">string</a>) (\*<a href="https://pkg.go.dev/github.com/anthropics/anthropic-sdk-go/v2">anthropic</a>.<a href="https://pkg.go.dev/github.com/anthropics/anthropic-sdk-go/v2#FederationIssuer">FederationIssuer</a>, <a href="https://pkg.go.dev/builtin#error">error</a>)</code>

### Rules

Params Types:

- <a href="https://pkg.go.dev/github.com/anthropics/anthropic-sdk-go/v2">anthropic</a>.<a href="https://pkg.go.dev/github.com/anthropics/anthropic-sdk-go/v2#FederationRuleMatchParam">FederationRuleMatchParam</a>
- <a href="https://pkg.go.dev/github.com/anthropics/anthropic-sdk-go/v2">anthropic</a>.<a href="https://pkg.go.dev/github.com/anthropics/anthropic-sdk-go/v2#ServiceAccountTargetParam">ServiceAccountTargetParam</a>

Response Types:

- <a href="https://pkg.go.dev/github.com/anthropics/anthropic-sdk-go/v2">anthropic</a>.<a href="https://pkg.go.dev/github.com/anthropics/anthropic-sdk-go/v2#FederationRule">FederationRule</a>
- <a href="https://pkg.go.dev/github.com/anthropics/anthropic-sdk-go/v2">anthropic</a>.<a href="https://pkg.go.dev/github.com/anthropics/anthropic-sdk-go/v2#FederationRuleMatch">FederationRuleMatch</a>
- <a href="https://pkg.go.dev/github.com/anthropics/anthropic-sdk-go/v2">anthropic</a>.<a href="https://pkg.go.dev/github.com/anthropics/anthropic-sdk-go/v2#FederationRuleWorkspace">FederationRuleWorkspace</a>
- <a href="https://pkg.go.dev/github.com/anthropics/anthropic-sdk-go/v2">anthropic</a>.<a href="https://pkg.go.dev/github.com/anthropics/anthropic-sdk-go/v2#ServiceAccountTarget">ServiceAccountTarget</a>

Methods:

- <code title="post /v1/organizations/federation_rules">client.Organization.Federation.Rules.<a href="https://pkg.go.dev/github.com/anthropics/anthropic-sdk-go/v2#OrganizationFederationRuleService.New">New</a>(ctx <a href="https://pkg.go.dev/context">context</a>.<a href="https://pkg.go.dev/context#Context">Context</a>, body <a href="https://pkg.go.dev/github.com/anthropics/anthropic-sdk-go/v2">anthropic</a>.<a href="https://pkg.go.dev/github.com/anthropics/anthropic-sdk-go/v2#OrganizationFederationRuleNewParams">OrganizationFederationRuleNewParams</a>) (\*<a href="https://pkg.go.dev/github.com/anthropics/anthropic-sdk-go/v2">anthropic</a>.<a href="https://pkg.go.dev/github.com/anthropics/anthropic-sdk-go/v2#FederationRule">FederationRule</a>, <a href="https://pkg.go.dev/builtin#error">error</a>)</code>
- <code title="get /v1/organizations/federation_rules/{federation_rule_id}">client.Organization.Federation.Rules.<a href="https://pkg.go.dev/github.com/anthropics/anthropic-sdk-go/v2#OrganizationFederationRuleService.Get">Get</a>(ctx <a href="https://pkg.go.dev/context">context</a>.<a href="https://pkg.go.dev/context#Context">Context</a>, federationRuleID <a href="https://pkg.go.dev/builtin#string">string</a>) (\*<a href="https://pkg.go.dev/github.com/anthropics/anthropic-sdk-go/v2">anthropic</a>.<a href="https://pkg.go.dev/github.com/anthropics/anthropic-sdk-go/v2#FederationRule">FederationRule</a>, <a href="https://pkg.go.dev/builtin#error">error</a>)</code>
- <code title="post /v1/organizations/federation_rules/{federation_rule_id}">client.Organization.Federation.Rules.<a href="https://pkg.go.dev/github.com/anthropics/anthropic-sdk-go/v2#OrganizationFederationRuleService.Update">Update</a>(ctx <a href="https://pkg.go.dev/context">context</a>.<a href="https://pkg.go.dev/context#Context">Context</a>, federationRuleID <a href="https://pkg.go.dev/builtin#string">string</a>, body <a href="https://pkg.go.dev/github.com/anthropics/anthropic-sdk-go/v2">anthropic</a>.<a href="https://pkg.go.dev/github.com/anthropics/anthropic-sdk-go/v2#OrganizationFederationRuleUpdateParams">OrganizationFederationRuleUpdateParams</a>) (\*<a href="https://pkg.go.dev/github.com/anthropics/anthropic-sdk-go/v2">anthropic</a>.<a href="https://pkg.go.dev/github.com/anthropics/anthropic-sdk-go/v2#FederationRule">FederationRule</a>, <a href="https://pkg.go.dev/builtin#error">error</a>)</code>
- <code title="get /v1/organizations/federation_rules">client.Organization.Federation.Rules.<a href="https://pkg.go.dev/github.com/anthropics/anthropic-sdk-go/v2#OrganizationFederationRuleService.List">List</a>(ctx <a href="https://pkg.go.dev/context">context</a>.<a href="https://pkg.go.dev/context#Context">Context</a>, query <a href="https://pkg.go.dev/github.com/anthropics/anthropic-sdk-go/v2">anthropic</a>.<a href="https://pkg.go.dev/github.com/anthropics/anthropic-sdk-go/v2#OrganizationFederationRuleListParams">OrganizationFederationRuleListParams</a>) (\*<a href="https://pkg.go.dev/github.com/anthropics/anthropic-sdk-go/v2/packages/pagination">pagination</a>.<a href="https://pkg.go.dev/github.com/anthropics/anthropic-sdk-go/v2/packages/pagination#PageCursor">PageCursor</a>[<a href="https://pkg.go.dev/github.com/anthropics/anthropic-sdk-go/v2">anthropic</a>.<a href="https://pkg.go.dev/github.com/anthropics/anthropic-sdk-go/v2#FederationRule">FederationRule</a>], <a href="https://pkg.go.dev/builtin#error">error</a>)</code>
- <code title="post /v1/organizations/federation_rules/{federation_rule_id}/archive">client.Organization.Federation.Rules.<a href="https://pkg.go.dev/github.com/anthropics/anthropic-sdk-go/v2#OrganizationFederationRuleService.Archive">Archive</a>(ctx <a href="https://pkg.go.dev/context">context</a>.<a href="https://pkg.go.dev/context#Context">Context</a>, federationRuleID <a href="https://pkg.go.dev/builtin#string">string</a>) (\*<a href="https://pkg.go.dev/github.com/anthropics/anthropic-sdk-go/v2">anthropic</a>.<a href="https://pkg.go.dev/github.com/anthropics/anthropic-sdk-go/v2#FederationRule">FederationRule</a>, <a href="https://pkg.go.dev/builtin#error">error</a>)</code>

#### Workspaces

Response Types:

- <a href="https://pkg.go.dev/github.com/anthropics/anthropic-sdk-go/v2">anthropic</a>.<a href="https://pkg.go.dev/github.com/anthropics/anthropic-sdk-go/v2#OrganizationFederationRuleWorkspaceRemoveResponse">OrganizationFederationRuleWorkspaceRemoveResponse</a>

Methods:

- <code title="get /v1/organizations/federation_rules/{federation_rule_id}/workspaces">client.Organization.Federation.Rules.Workspaces.<a href="https://pkg.go.dev/github.com/anthropics/anthropic-sdk-go/v2#OrganizationFederationRuleWorkspaceService.List">List</a>(ctx <a href="https://pkg.go.dev/context">context</a>.<a href="https://pkg.go.dev/context#Context">Context</a>, federationRuleID <a href="https://pkg.go.dev/builtin#string">string</a>, query <a href="https://pkg.go.dev/github.com/anthropics/anthropic-sdk-go/v2">anthropic</a>.<a href="https://pkg.go.dev/github.com/anthropics/anthropic-sdk-go/v2#OrganizationFederationRuleWorkspaceListParams">OrganizationFederationRuleWorkspaceListParams</a>) (\*<a href="https://pkg.go.dev/github.com/anthropics/anthropic-sdk-go/v2/packages/pagination">pagination</a>.<a href="https://pkg.go.dev/github.com/anthropics/anthropic-sdk-go/v2/packages/pagination#PageCursor">PageCursor</a>[<a href="https://pkg.go.dev/github.com/anthropics/anthropic-sdk-go/v2">anthropic</a>.<a href="https://pkg.go.dev/github.com/anthropics/anthropic-sdk-go/v2#FederationRuleWorkspace">FederationRuleWorkspace</a>], <a href="https://pkg.go.dev/builtin#error">error</a>)</code>
- <code title="post /v1/organizations/federation_rules/{federation_rule_id}/workspaces">client.Organization.Federation.Rules.Workspaces.<a href="https://pkg.go.dev/github.com/anthropics/anthropic-sdk-go/v2#OrganizationFederationRuleWorkspaceService.Add">Add</a>(ctx <a href="https://pkg.go.dev/context">context</a>.<a href="https://pkg.go.dev/context#Context">Context</a>, federationRuleID <a href="https://pkg.go.dev/builtin#string">string</a>, body <a href="https://pkg.go.dev/github.com/anthropics/anthropic-sdk-go/v2">anthropic</a>.<a href="https://pkg.go.dev/github.com/anthropics/anthropic-sdk-go/v2#OrganizationFederationRuleWorkspaceAddParams">OrganizationFederationRuleWorkspaceAddParams</a>) (\*<a href="https://pkg.go.dev/github.com/anthropics/anthropic-sdk-go/v2">anthropic</a>.<a href="https://pkg.go.dev/github.com/anthropics/anthropic-sdk-go/v2#FederationRuleWorkspace">FederationRuleWorkspace</a>, <a href="https://pkg.go.dev/builtin#error">error</a>)</code>
- <code title="delete /v1/organizations/federation_rules/{federation_rule_id}/workspaces/{workspace_id}">client.Organization.Federation.Rules.Workspaces.<a href="https://pkg.go.dev/github.com/anthropics/anthropic-sdk-go/v2#OrganizationFederationRuleWorkspaceService.Remove">Remove</a>(ctx <a href="https://pkg.go.dev/context">context</a>.<a href="https://pkg.go.dev/context#Context">Context</a>, workspaceID <a href="https://pkg.go.dev/builtin#string">string</a>, body <a href="https://pkg.go.dev/github.com/anthropics/anthropic-sdk-go/v2">anthropic</a>.<a href="https://pkg.go.dev/github.com/anthropics/anthropic-sdk-go/v2#OrganizationFederationRuleWorkspaceRemoveParams">OrganizationFederationRuleWorkspaceRemoveParams</a>) (\*<a href="https://pkg.go.dev/github.com/anthropics/anthropic-sdk-go/v2">anthropic</a>.<a href="https://pkg.go.dev/github.com/anthropics/anthropic-sdk-go/v2#OrganizationFederationRuleWorkspaceRemoveResponse">OrganizationFederationRuleWorkspaceRemoveResponse</a>, <a href="https://pkg.go.dev/builtin#error">error</a>)</code>

## Invites

Response Types:

- <a href="https://pkg.go.dev/github.com/anthropics/anthropic-sdk-go/v2">anthropic</a>.<a href="https://pkg.go.dev/github.com/anthropics/anthropic-sdk-go/v2#AlreadyMemberErrorDetails">AlreadyMemberErrorDetails</a>
- <a href="https://pkg.go.dev/github.com/anthropics/anthropic-sdk-go/v2">anthropic</a>.<a href="https://pkg.go.dev/github.com/anthropics/anthropic-sdk-go/v2#CannotInviteEmailsWithUnverifiedDomainsErrorDetails">CannotInviteEmailsWithUnverifiedDomainsErrorDetails</a>
- <a href="https://pkg.go.dev/github.com/anthropics/anthropic-sdk-go/v2">anthropic</a>.<a href="https://pkg.go.dev/github.com/anthropics/anthropic-sdk-go/v2#EmailDomainNotAllowedErrorDetails">EmailDomainNotAllowedErrorDetails</a>
- <a href="https://pkg.go.dev/github.com/anthropics/anthropic-sdk-go/v2">anthropic</a>.<a href="https://pkg.go.dev/github.com/anthropics/anthropic-sdk-go/v2#InviteAlreadyExistsErrorDetails">InviteAlreadyExistsErrorDetails</a>
- <a href="https://pkg.go.dev/github.com/anthropics/anthropic-sdk-go/v2">anthropic</a>.<a href="https://pkg.go.dev/github.com/anthropics/anthropic-sdk-go/v2#OrganizationInvite">OrganizationInvite</a>
- <a href="https://pkg.go.dev/github.com/anthropics/anthropic-sdk-go/v2">anthropic</a>.<a href="https://pkg.go.dev/github.com/anthropics/anthropic-sdk-go/v2#OrganizationInviteDeleteResponse">OrganizationInviteDeleteResponse</a>

Methods:

- <code title="post /v1/organizations/invites">client.Organization.Invites.<a href="https://pkg.go.dev/github.com/anthropics/anthropic-sdk-go/v2#OrganizationInviteService.New">New</a>(ctx <a href="https://pkg.go.dev/context">context</a>.<a href="https://pkg.go.dev/context#Context">Context</a>, body <a href="https://pkg.go.dev/github.com/anthropics/anthropic-sdk-go/v2">anthropic</a>.<a href="https://pkg.go.dev/github.com/anthropics/anthropic-sdk-go/v2#OrganizationInviteNewParams">OrganizationInviteNewParams</a>) (\*<a href="https://pkg.go.dev/github.com/anthropics/anthropic-sdk-go/v2">anthropic</a>.<a href="https://pkg.go.dev/github.com/anthropics/anthropic-sdk-go/v2#OrganizationInvite">OrganizationInvite</a>, <a href="https://pkg.go.dev/builtin#error">error</a>)</code>
- <code title="get /v1/organizations/invites/{invite_id}">client.Organization.Invites.<a href="https://pkg.go.dev/github.com/anthropics/anthropic-sdk-go/v2#OrganizationInviteService.Get">Get</a>(ctx <a href="https://pkg.go.dev/context">context</a>.<a href="https://pkg.go.dev/context#Context">Context</a>, inviteID <a href="https://pkg.go.dev/builtin#string">string</a>) (\*<a href="https://pkg.go.dev/github.com/anthropics/anthropic-sdk-go/v2">anthropic</a>.<a href="https://pkg.go.dev/github.com/anthropics/anthropic-sdk-go/v2#OrganizationInvite">OrganizationInvite</a>, <a href="https://pkg.go.dev/builtin#error">error</a>)</code>
- <code title="get /v1/organizations/invites">client.Organization.Invites.<a href="https://pkg.go.dev/github.com/anthropics/anthropic-sdk-go/v2#OrganizationInviteService.List">List</a>(ctx <a href="https://pkg.go.dev/context">context</a>.<a href="https://pkg.go.dev/context#Context">Context</a>, query <a href="https://pkg.go.dev/github.com/anthropics/anthropic-sdk-go/v2">anthropic</a>.<a href="https://pkg.go.dev/github.com/anthropics/anthropic-sdk-go/v2#OrganizationInviteListParams">OrganizationInviteListParams</a>) (\*<a href="https://pkg.go.dev/github.com/anthropics/anthropic-sdk-go/v2/packages/pagination">pagination</a>.<a href="https://pkg.go.dev/github.com/anthropics/anthropic-sdk-go/v2/packages/pagination#Page">Page</a>[<a href="https://pkg.go.dev/github.com/anthropics/anthropic-sdk-go/v2">anthropic</a>.<a href="https://pkg.go.dev/github.com/anthropics/anthropic-sdk-go/v2#OrganizationInvite">OrganizationInvite</a>], <a href="https://pkg.go.dev/builtin#error">error</a>)</code>
- <code title="delete /v1/organizations/invites/{invite_id}">client.Organization.Invites.<a href="https://pkg.go.dev/github.com/anthropics/anthropic-sdk-go/v2#OrganizationInviteService.Delete">Delete</a>(ctx <a href="https://pkg.go.dev/context">context</a>.<a href="https://pkg.go.dev/context#Context">Context</a>, inviteID <a href="https://pkg.go.dev/builtin#string">string</a>) (\*<a href="https://pkg.go.dev/github.com/anthropics/anthropic-sdk-go/v2">anthropic</a>.<a href="https://pkg.go.dev/github.com/anthropics/anthropic-sdk-go/v2#OrganizationInviteDeleteResponse">OrganizationInviteDeleteResponse</a>, <a href="https://pkg.go.dev/builtin#error">error</a>)</code>

## ServiceAccounts

Response Types:

- <a href="https://pkg.go.dev/github.com/anthropics/anthropic-sdk-go/v2">anthropic</a>.<a href="https://pkg.go.dev/github.com/anthropics/anthropic-sdk-go/v2#ServiceAccount">ServiceAccount</a>
- <a href="https://pkg.go.dev/github.com/anthropics/anthropic-sdk-go/v2">anthropic</a>.<a href="https://pkg.go.dev/github.com/anthropics/anthropic-sdk-go/v2#ServiceAccountWorkspaceMember">ServiceAccountWorkspaceMember</a>

Methods:

- <code title="post /v1/organizations/service_accounts">client.Organization.ServiceAccounts.<a href="https://pkg.go.dev/github.com/anthropics/anthropic-sdk-go/v2#OrganizationServiceAccountService.New">New</a>(ctx <a href="https://pkg.go.dev/context">context</a>.<a href="https://pkg.go.dev/context#Context">Context</a>, body <a href="https://pkg.go.dev/github.com/anthropics/anthropic-sdk-go/v2">anthropic</a>.<a href="https://pkg.go.dev/github.com/anthropics/anthropic-sdk-go/v2#OrganizationServiceAccountNewParams">OrganizationServiceAccountNewParams</a>) (\*<a href="https://pkg.go.dev/github.com/anthropics/anthropic-sdk-go/v2">anthropic</a>.<a href="https://pkg.go.dev/github.com/anthropics/anthropic-sdk-go/v2#ServiceAccount">ServiceAccount</a>, <a href="https://pkg.go.dev/builtin#error">error</a>)</code>
- <code title="get /v1/organizations/service_accounts/{service_account_id}">client.Organization.ServiceAccounts.<a href="https://pkg.go.dev/github.com/anthropics/anthropic-sdk-go/v2#OrganizationServiceAccountService.Get">Get</a>(ctx <a href="https://pkg.go.dev/context">context</a>.<a href="https://pkg.go.dev/context#Context">Context</a>, serviceAccountID <a href="https://pkg.go.dev/builtin#string">string</a>) (\*<a href="https://pkg.go.dev/github.com/anthropics/anthropic-sdk-go/v2">anthropic</a>.<a href="https://pkg.go.dev/github.com/anthropics/anthropic-sdk-go/v2#ServiceAccount">ServiceAccount</a>, <a href="https://pkg.go.dev/builtin#error">error</a>)</code>
- <code title="post /v1/organizations/service_accounts/{service_account_id}">client.Organization.ServiceAccounts.<a href="https://pkg.go.dev/github.com/anthropics/anthropic-sdk-go/v2#OrganizationServiceAccountService.Update">Update</a>(ctx <a href="https://pkg.go.dev/context">context</a>.<a href="https://pkg.go.dev/context#Context">Context</a>, serviceAccountID <a href="https://pkg.go.dev/builtin#string">string</a>, body <a href="https://pkg.go.dev/github.com/anthropics/anthropic-sdk-go/v2">anthropic</a>.<a href="https://pkg.go.dev/github.com/anthropics/anthropic-sdk-go/v2#OrganizationServiceAccountUpdateParams">OrganizationServiceAccountUpdateParams</a>) (\*<a href="https://pkg.go.dev/github.com/anthropics/anthropic-sdk-go/v2">anthropic</a>.<a href="https://pkg.go.dev/github.com/anthropics/anthropic-sdk-go/v2#ServiceAccount">ServiceAccount</a>, <a href="https://pkg.go.dev/builtin#error">error</a>)</code>
- <code title="get /v1/organizations/service_accounts">client.Organization.ServiceAccounts.<a href="https://pkg.go.dev/github.com/anthropics/anthropic-sdk-go/v2#OrganizationServiceAccountService.List">List</a>(ctx <a href="https://pkg.go.dev/context">context</a>.<a href="https://pkg.go.dev/context#Context">Context</a>, query <a href="https://pkg.go.dev/github.com/anthropics/anthropic-sdk-go/v2">anthropic</a>.<a href="https://pkg.go.dev/github.com/anthropics/anthropic-sdk-go/v2#OrganizationServiceAccountListParams">OrganizationServiceAccountListParams</a>) (\*<a href="https://pkg.go.dev/github.com/anthropics/anthropic-sdk-go/v2/packages/pagination">pagination</a>.<a href="https://pkg.go.dev/github.com/anthropics/anthropic-sdk-go/v2/packages/pagination#PageCursor">PageCursor</a>[<a href="https://pkg.go.dev/github.com/anthropics/anthropic-sdk-go/v2">anthropic</a>.<a href="https://pkg.go.dev/github.com/anthropics/anthropic-sdk-go/v2#ServiceAccount">ServiceAccount</a>], <a href="https://pkg.go.dev/builtin#error">error</a>)</code>
- <code title="post /v1/organizations/service_accounts/{service_account_id}/archive">client.Organization.ServiceAccounts.<a href="https://pkg.go.dev/github.com/anthropics/anthropic-sdk-go/v2#OrganizationServiceAccountService.Archive">Archive</a>(ctx <a href="https://pkg.go.dev/context">context</a>.<a href="https://pkg.go.dev/context#Context">Context</a>, serviceAccountID <a href="https://pkg.go.dev/builtin#string">string</a>) (\*<a href="https://pkg.go.dev/github.com/anthropics/anthropic-sdk-go/v2">anthropic</a>.<a href="https://pkg.go.dev/github.com/anthropics/anthropic-sdk-go/v2#ServiceAccount">ServiceAccount</a>, <a href="https://pkg.go.dev/builtin#error">error</a>)</code>

### Workspaces

Response Types:

- <a href="https://pkg.go.dev/github.com/anthropics/anthropic-sdk-go/v2">anthropic</a>.<a href="https://pkg.go.dev/github.com/anthropics/anthropic-sdk-go/v2#OrganizationServiceAccountWorkspaceRemoveResponse">OrganizationServiceAccountWorkspaceRemoveResponse</a>

Methods:

- <code title="get /v1/organizations/service_accounts/{service_account_id}/workspaces">client.Organization.ServiceAccounts.Workspaces.<a href="https://pkg.go.dev/github.com/anthropics/anthropic-sdk-go/v2#OrganizationServiceAccountWorkspaceService.List">List</a>(ctx <a href="https://pkg.go.dev/context">context</a>.<a href="https://pkg.go.dev/context#Context">Context</a>, serviceAccountID <a href="https://pkg.go.dev/builtin#string">string</a>, query <a href="https://pkg.go.dev/github.com/anthropics/anthropic-sdk-go/v2">anthropic</a>.<a href="https://pkg.go.dev/github.com/anthropics/anthropic-sdk-go/v2#OrganizationServiceAccountWorkspaceListParams">OrganizationServiceAccountWorkspaceListParams</a>) (\*<a href="https://pkg.go.dev/github.com/anthropics/anthropic-sdk-go/v2/packages/pagination">pagination</a>.<a href="https://pkg.go.dev/github.com/anthropics/anthropic-sdk-go/v2/packages/pagination#PageCursor">PageCursor</a>[<a href="https://pkg.go.dev/github.com/anthropics/anthropic-sdk-go/v2">anthropic</a>.<a href="https://pkg.go.dev/github.com/anthropics/anthropic-sdk-go/v2#ServiceAccountWorkspaceMember">ServiceAccountWorkspaceMember</a>], <a href="https://pkg.go.dev/builtin#error">error</a>)</code>
- <code title="post /v1/organizations/service_accounts/{service_account_id}/workspaces">client.Organization.ServiceAccounts.Workspaces.<a href="https://pkg.go.dev/github.com/anthropics/anthropic-sdk-go/v2#OrganizationServiceAccountWorkspaceService.Add">Add</a>(ctx <a href="https://pkg.go.dev/context">context</a>.<a href="https://pkg.go.dev/context#Context">Context</a>, serviceAccountID <a href="https://pkg.go.dev/builtin#string">string</a>, body <a href="https://pkg.go.dev/github.com/anthropics/anthropic-sdk-go/v2">anthropic</a>.<a href="https://pkg.go.dev/github.com/anthropics/anthropic-sdk-go/v2#OrganizationServiceAccountWorkspaceAddParams">OrganizationServiceAccountWorkspaceAddParams</a>) (\*<a href="https://pkg.go.dev/github.com/anthropics/anthropic-sdk-go/v2">anthropic</a>.<a href="https://pkg.go.dev/github.com/anthropics/anthropic-sdk-go/v2#ServiceAccountWorkspaceMember">ServiceAccountWorkspaceMember</a>, <a href="https://pkg.go.dev/builtin#error">error</a>)</code>
- <code title="delete /v1/organizations/service_accounts/{service_account_id}/workspaces/{workspace_id}">client.Organization.ServiceAccounts.Workspaces.<a href="https://pkg.go.dev/github.com/anthropics/anthropic-sdk-go/v2#OrganizationServiceAccountWorkspaceService.Remove">Remove</a>(ctx <a href="https://pkg.go.dev/context">context</a>.<a href="https://pkg.go.dev/context#Context">Context</a>, workspaceID <a href="https://pkg.go.dev/builtin#string">string</a>, body <a href="https://pkg.go.dev/github.com/anthropics/anthropic-sdk-go/v2">anthropic</a>.<a href="https://pkg.go.dev/github.com/anthropics/anthropic-sdk-go/v2#OrganizationServiceAccountWorkspaceRemoveParams">OrganizationServiceAccountWorkspaceRemoveParams</a>) (\*<a href="https://pkg.go.dev/github.com/anthropics/anthropic-sdk-go/v2">anthropic</a>.<a href="https://pkg.go.dev/github.com/anthropics/anthropic-sdk-go/v2#OrganizationServiceAccountWorkspaceRemoveResponse">OrganizationServiceAccountWorkspaceRemoveResponse</a>, <a href="https://pkg.go.dev/builtin#error">error</a>)</code>

## Users

Response Types:

- <a href="https://pkg.go.dev/github.com/anthropics/anthropic-sdk-go/v2">anthropic</a>.<a href="https://pkg.go.dev/github.com/anthropics/anthropic-sdk-go/v2#CannotRemoveLastMemberErrorDetails">CannotRemoveLastMemberErrorDetails</a>
- <a href="https://pkg.go.dev/github.com/anthropics/anthropic-sdk-go/v2">anthropic</a>.<a href="https://pkg.go.dev/github.com/anthropics/anthropic-sdk-go/v2#OrganizationUser">OrganizationUser</a>
- <a href="https://pkg.go.dev/github.com/anthropics/anthropic-sdk-go/v2">anthropic</a>.<a href="https://pkg.go.dev/github.com/anthropics/anthropic-sdk-go/v2#OrganizationUserRemoveResponse">OrganizationUserRemoveResponse</a>

Methods:

- <code title="get /v1/organizations/users/{user_id}">client.Organization.Users.<a href="https://pkg.go.dev/github.com/anthropics/anthropic-sdk-go/v2#OrganizationUserService.Get">Get</a>(ctx <a href="https://pkg.go.dev/context">context</a>.<a href="https://pkg.go.dev/context#Context">Context</a>, userID <a href="https://pkg.go.dev/builtin#string">string</a>) (\*<a href="https://pkg.go.dev/github.com/anthropics/anthropic-sdk-go/v2">anthropic</a>.<a href="https://pkg.go.dev/github.com/anthropics/anthropic-sdk-go/v2#OrganizationUser">OrganizationUser</a>, <a href="https://pkg.go.dev/builtin#error">error</a>)</code>
- <code title="post /v1/organizations/users/{user_id}">client.Organization.Users.<a href="https://pkg.go.dev/github.com/anthropics/anthropic-sdk-go/v2#OrganizationUserService.Update">Update</a>(ctx <a href="https://pkg.go.dev/context">context</a>.<a href="https://pkg.go.dev/context#Context">Context</a>, userID <a href="https://pkg.go.dev/builtin#string">string</a>, body <a href="https://pkg.go.dev/github.com/anthropics/anthropic-sdk-go/v2">anthropic</a>.<a href="https://pkg.go.dev/github.com/anthropics/anthropic-sdk-go/v2#OrganizationUserUpdateParams">OrganizationUserUpdateParams</a>) (\*<a href="https://pkg.go.dev/github.com/anthropics/anthropic-sdk-go/v2">anthropic</a>.<a href="https://pkg.go.dev/github.com/anthropics/anthropic-sdk-go/v2#OrganizationUser">OrganizationUser</a>, <a href="https://pkg.go.dev/builtin#error">error</a>)</code>
- <code title="get /v1/organizations/users">client.Organization.Users.<a href="https://pkg.go.dev/github.com/anthropics/anthropic-sdk-go/v2#OrganizationUserService.List">List</a>(ctx <a href="https://pkg.go.dev/context">context</a>.<a href="https://pkg.go.dev/context#Context">Context</a>, query <a href="https://pkg.go.dev/github.com/anthropics/anthropic-sdk-go/v2">anthropic</a>.<a href="https://pkg.go.dev/github.com/anthropics/anthropic-sdk-go/v2#OrganizationUserListParams">OrganizationUserListParams</a>) (\*<a href="https://pkg.go.dev/github.com/anthropics/anthropic-sdk-go/v2/packages/pagination">pagination</a>.<a href="https://pkg.go.dev/github.com/anthropics/anthropic-sdk-go/v2/packages/pagination#Page">Page</a>[<a href="https://pkg.go.dev/github.com/anthropics/anthropic-sdk-go/v2">anthropic</a>.<a href="https://pkg.go.dev/github.com/anthropics/anthropic-sdk-go/v2#OrganizationUser">OrganizationUser</a>], <a href="https://pkg.go.dev/builtin#error">error</a>)</code>
- <code title="delete /v1/organizations/users/{user_id}">client.Organization.Users.<a href="https://pkg.go.dev/github.com/anthropics/anthropic-sdk-go/v2#OrganizationUserService.Remove">Remove</a>(ctx <a href="https://pkg.go.dev/context">context</a>.<a href="https://pkg.go.dev/context#Context">Context</a>, userID <a href="https://pkg.go.dev/builtin#string">string</a>) (\*<a href="https://pkg.go.dev/github.com/anthropics/anthropic-sdk-go/v2">anthropic</a>.<a href="https://pkg.go.dev/github.com/anthropics/anthropic-sdk-go/v2#OrganizationUserRemoveResponse">OrganizationUserRemoveResponse</a>, <a href="https://pkg.go.dev/builtin#error">error</a>)</code>

## Workspaces

Params Types:

- <a href="https://pkg.go.dev/github.com/anthropics/anthropic-sdk-go/v2">anthropic</a>.<a href="https://pkg.go.dev/github.com/anthropics/anthropic-sdk-go/v2#AllowedInferenceGeo">AllowedInferenceGeo</a>
- <a href="https://pkg.go.dev/github.com/anthropics/anthropic-sdk-go/v2">anthropic</a>.<a href="https://pkg.go.dev/github.com/anthropics/anthropic-sdk-go/v2#DataResidencyCreateConfigParam">DataResidencyCreateConfigParam</a>
- <a href="https://pkg.go.dev/github.com/anthropics/anthropic-sdk-go/v2">anthropic</a>.<a href="https://pkg.go.dev/github.com/anthropics/anthropic-sdk-go/v2#DataResidencyUpdateConfigParam">DataResidencyUpdateConfigParam</a>
- <a href="https://pkg.go.dev/github.com/anthropics/anthropic-sdk-go/v2">anthropic</a>.<a href="https://pkg.go.dev/github.com/anthropics/anthropic-sdk-go/v2#NoBillingWorkspaceRole">NoBillingWorkspaceRole</a>
- <a href="https://pkg.go.dev/github.com/anthropics/anthropic-sdk-go/v2">anthropic</a>.<a href="https://pkg.go.dev/github.com/anthropics/anthropic-sdk-go/v2#WorkspaceRole">WorkspaceRole</a>

Response Types:

- <a href="https://pkg.go.dev/github.com/anthropics/anthropic-sdk-go/v2">anthropic</a>.<a href="https://pkg.go.dev/github.com/anthropics/anthropic-sdk-go/v2#AllowedInferenceGeo">AllowedInferenceGeo</a>
- <a href="https://pkg.go.dev/github.com/anthropics/anthropic-sdk-go/v2">anthropic</a>.<a href="https://pkg.go.dev/github.com/anthropics/anthropic-sdk-go/v2#BAAConfirmationRequiredErrorDetails">BAAConfirmationRequiredErrorDetails</a>
- <a href="https://pkg.go.dev/github.com/anthropics/anthropic-sdk-go/v2">anthropic</a>.<a href="https://pkg.go.dev/github.com/anthropics/anthropic-sdk-go/v2#DataResidency">DataResidency</a>
- <a href="https://pkg.go.dev/github.com/anthropics/anthropic-sdk-go/v2">anthropic</a>.<a href="https://pkg.go.dev/github.com/anthropics/anthropic-sdk-go/v2#KeyProfileMismatchErrorDetails">KeyProfileMismatchErrorDetails</a>
- <a href="https://pkg.go.dev/github.com/anthropics/anthropic-sdk-go/v2">anthropic</a>.<a href="https://pkg.go.dev/github.com/anthropics/anthropic-sdk-go/v2#StorageAttachedDuringArchiveErrorDetails">StorageAttachedDuringArchiveErrorDetails</a>
- <a href="https://pkg.go.dev/github.com/anthropics/anthropic-sdk-go/v2">anthropic</a>.<a href="https://pkg.go.dev/github.com/anthropics/anthropic-sdk-go/v2#StorageProfileMismatchErrorDetails">StorageProfileMismatchErrorDetails</a>
- <a href="https://pkg.go.dev/github.com/anthropics/anthropic-sdk-go/v2">anthropic</a>.<a href="https://pkg.go.dev/github.com/anthropics/anthropic-sdk-go/v2#UserProfileClearedErrorDetails">UserProfileClearedErrorDetails</a>
- <a href="https://pkg.go.dev/github.com/anthropics/anthropic-sdk-go/v2">anthropic</a>.<a href="https://pkg.go.dev/github.com/anthropics/anthropic-sdk-go/v2#Workspace">Workspace</a>
- <a href="https://pkg.go.dev/github.com/anthropics/anthropic-sdk-go/v2">anthropic</a>.<a href="https://pkg.go.dev/github.com/anthropics/anthropic-sdk-go/v2#WorkspaceCreatedIncompleteErrorDetails">WorkspaceCreatedIncompleteErrorDetails</a>
- <a href="https://pkg.go.dev/github.com/anthropics/anthropic-sdk-go/v2">anthropic</a>.<a href="https://pkg.go.dev/github.com/anthropics/anthropic-sdk-go/v2#WorkspaceMember">WorkspaceMember</a>
- <a href="https://pkg.go.dev/github.com/anthropics/anthropic-sdk-go/v2">anthropic</a>.<a href="https://pkg.go.dev/github.com/anthropics/anthropic-sdk-go/v2#WorkspaceMemberLimitExceededErrorDetails">WorkspaceMemberLimitExceededErrorDetails</a>
- <a href="https://pkg.go.dev/github.com/anthropics/anthropic-sdk-go/v2">anthropic</a>.<a href="https://pkg.go.dev/github.com/anthropics/anthropic-sdk-go/v2#WorkspacePolicyField">WorkspacePolicyField</a>
- <a href="https://pkg.go.dev/github.com/anthropics/anthropic-sdk-go/v2">anthropic</a>.<a href="https://pkg.go.dev/github.com/anthropics/anthropic-sdk-go/v2#WorkspacePolicyViolationErrorDetails">WorkspacePolicyViolationErrorDetails</a>
- <a href="https://pkg.go.dev/github.com/anthropics/anthropic-sdk-go/v2">anthropic</a>.<a href="https://pkg.go.dev/github.com/anthropics/anthropic-sdk-go/v2#WorkspaceRole">WorkspaceRole</a>

Methods:

- <code title="post /v1/organizations/workspaces">client.Organization.Workspaces.<a href="https://pkg.go.dev/github.com/anthropics/anthropic-sdk-go/v2#OrganizationWorkspaceService.New">New</a>(ctx <a href="https://pkg.go.dev/context">context</a>.<a href="https://pkg.go.dev/context#Context">Context</a>, body <a href="https://pkg.go.dev/github.com/anthropics/anthropic-sdk-go/v2">anthropic</a>.<a href="https://pkg.go.dev/github.com/anthropics/anthropic-sdk-go/v2#OrganizationWorkspaceNewParams">OrganizationWorkspaceNewParams</a>) (\*<a href="https://pkg.go.dev/github.com/anthropics/anthropic-sdk-go/v2">anthropic</a>.<a href="https://pkg.go.dev/github.com/anthropics/anthropic-sdk-go/v2#Workspace">Workspace</a>, <a href="https://pkg.go.dev/builtin#error">error</a>)</code>
- <code title="get /v1/organizations/workspaces/{workspace_id}">client.Organization.Workspaces.<a href="https://pkg.go.dev/github.com/anthropics/anthropic-sdk-go/v2#OrganizationWorkspaceService.Get">Get</a>(ctx <a href="https://pkg.go.dev/context">context</a>.<a href="https://pkg.go.dev/context#Context">Context</a>, workspaceID <a href="https://pkg.go.dev/builtin#string">string</a>) (\*<a href="https://pkg.go.dev/github.com/anthropics/anthropic-sdk-go/v2">anthropic</a>.<a href="https://pkg.go.dev/github.com/anthropics/anthropic-sdk-go/v2#Workspace">Workspace</a>, <a href="https://pkg.go.dev/builtin#error">error</a>)</code>
- <code title="post /v1/organizations/workspaces/{workspace_id}">client.Organization.Workspaces.<a href="https://pkg.go.dev/github.com/anthropics/anthropic-sdk-go/v2#OrganizationWorkspaceService.Update">Update</a>(ctx <a href="https://pkg.go.dev/context">context</a>.<a href="https://pkg.go.dev/context#Context">Context</a>, workspaceID <a href="https://pkg.go.dev/builtin#string">string</a>, body <a href="https://pkg.go.dev/github.com/anthropics/anthropic-sdk-go/v2">anthropic</a>.<a href="https://pkg.go.dev/github.com/anthropics/anthropic-sdk-go/v2#OrganizationWorkspaceUpdateParams">OrganizationWorkspaceUpdateParams</a>) (\*<a href="https://pkg.go.dev/github.com/anthropics/anthropic-sdk-go/v2">anthropic</a>.<a href="https://pkg.go.dev/github.com/anthropics/anthropic-sdk-go/v2#Workspace">Workspace</a>, <a href="https://pkg.go.dev/builtin#error">error</a>)</code>
- <code title="get /v1/organizations/workspaces">client.Organization.Workspaces.<a href="https://pkg.go.dev/github.com/anthropics/anthropic-sdk-go/v2#OrganizationWorkspaceService.List">List</a>(ctx <a href="https://pkg.go.dev/context">context</a>.<a href="https://pkg.go.dev/context#Context">Context</a>, query <a href="https://pkg.go.dev/github.com/anthropics/anthropic-sdk-go/v2">anthropic</a>.<a href="https://pkg.go.dev/github.com/anthropics/anthropic-sdk-go/v2#OrganizationWorkspaceListParams">OrganizationWorkspaceListParams</a>) (\*<a href="https://pkg.go.dev/github.com/anthropics/anthropic-sdk-go/v2/packages/pagination">pagination</a>.<a href="https://pkg.go.dev/github.com/anthropics/anthropic-sdk-go/v2/packages/pagination#Page">Page</a>[<a href="https://pkg.go.dev/github.com/anthropics/anthropic-sdk-go/v2">anthropic</a>.<a href="https://pkg.go.dev/github.com/anthropics/anthropic-sdk-go/v2#Workspace">Workspace</a>], <a href="https://pkg.go.dev/builtin#error">error</a>)</code>
- <code title="post /v1/organizations/workspaces/{workspace_id}/archive">client.Organization.Workspaces.<a href="https://pkg.go.dev/github.com/anthropics/anthropic-sdk-go/v2#OrganizationWorkspaceService.Archive">Archive</a>(ctx <a href="https://pkg.go.dev/context">context</a>.<a href="https://pkg.go.dev/context#Context">Context</a>, workspaceID <a href="https://pkg.go.dev/builtin#string">string</a>) (\*<a href="https://pkg.go.dev/github.com/anthropics/anthropic-sdk-go/v2">anthropic</a>.<a href="https://pkg.go.dev/github.com/anthropics/anthropic-sdk-go/v2#Workspace">Workspace</a>, <a href="https://pkg.go.dev/builtin#error">error</a>)</code>

### RateLimits

Params Types:

- <a href="https://pkg.go.dev/github.com/anthropics/anthropic-sdk-go/v2">anthropic</a>.<a href="https://pkg.go.dev/github.com/anthropics/anthropic-sdk-go/v2#WorkspaceRateLimitType">WorkspaceRateLimitType</a>
- <a href="https://pkg.go.dev/github.com/anthropics/anthropic-sdk-go/v2">anthropic</a>.<a href="https://pkg.go.dev/github.com/anthropics/anthropic-sdk-go/v2#WorkspaceRateLimitUpdateValueParam">WorkspaceRateLimitUpdateValueParam</a>

Response Types:

- <a href="https://pkg.go.dev/github.com/anthropics/anthropic-sdk-go/v2">anthropic</a>.<a href="https://pkg.go.dev/github.com/anthropics/anthropic-sdk-go/v2#WorkspaceRateLimit">WorkspaceRateLimit</a>
- <a href="https://pkg.go.dev/github.com/anthropics/anthropic-sdk-go/v2">anthropic</a>.<a href="https://pkg.go.dev/github.com/anthropics/anthropic-sdk-go/v2#WorkspaceRateLimitOrganizationSource">WorkspaceRateLimitOrganizationSource</a>
- <a href="https://pkg.go.dev/github.com/anthropics/anthropic-sdk-go/v2">anthropic</a>.<a href="https://pkg.go.dev/github.com/anthropics/anthropic-sdk-go/v2#WorkspaceRateLimitValue">WorkspaceRateLimitValue</a>
- <a href="https://pkg.go.dev/github.com/anthropics/anthropic-sdk-go/v2">anthropic</a>.<a href="https://pkg.go.dev/github.com/anthropics/anthropic-sdk-go/v2#WorkspaceRateLimitWorkspaceSource">WorkspaceRateLimitWorkspaceSource</a>

Methods:

- <code title="post /v1/organizations/workspaces/{workspace_id}/rate_limits/{rate_limit_id}">client.Organization.Workspaces.RateLimits.<a href="https://pkg.go.dev/github.com/anthropics/anthropic-sdk-go/v2#OrganizationWorkspaceRateLimitService.Update">Update</a>(ctx <a href="https://pkg.go.dev/context">context</a>.<a href="https://pkg.go.dev/context#Context">Context</a>, rateLimitID <a href="https://pkg.go.dev/builtin#string">string</a>, params <a href="https://pkg.go.dev/github.com/anthropics/anthropic-sdk-go/v2">anthropic</a>.<a href="https://pkg.go.dev/github.com/anthropics/anthropic-sdk-go/v2#OrganizationWorkspaceRateLimitUpdateParams">OrganizationWorkspaceRateLimitUpdateParams</a>) (\*<a href="https://pkg.go.dev/github.com/anthropics/anthropic-sdk-go/v2">anthropic</a>.<a href="https://pkg.go.dev/github.com/anthropics/anthropic-sdk-go/v2#WorkspaceRateLimit">WorkspaceRateLimit</a>, <a href="https://pkg.go.dev/builtin#error">error</a>)</code>
- <code title="get /v1/organizations/workspaces/{workspace_id}/rate_limits">client.Organization.Workspaces.RateLimits.<a href="https://pkg.go.dev/github.com/anthropics/anthropic-sdk-go/v2#OrganizationWorkspaceRateLimitService.List">List</a>(ctx <a href="https://pkg.go.dev/context">context</a>.<a href="https://pkg.go.dev/context#Context">Context</a>, workspaceID <a href="https://pkg.go.dev/builtin#string">string</a>, query <a href="https://pkg.go.dev/github.com/anthropics/anthropic-sdk-go/v2">anthropic</a>.<a href="https://pkg.go.dev/github.com/anthropics/anthropic-sdk-go/v2#OrganizationWorkspaceRateLimitListParams">OrganizationWorkspaceRateLimitListParams</a>) (\*<a href="https://pkg.go.dev/github.com/anthropics/anthropic-sdk-go/v2/packages/pagination">pagination</a>.<a href="https://pkg.go.dev/github.com/anthropics/anthropic-sdk-go/v2/packages/pagination#PageCursor">PageCursor</a>[<a href="https://pkg.go.dev/github.com/anthropics/anthropic-sdk-go/v2">anthropic</a>.<a href="https://pkg.go.dev/github.com/anthropics/anthropic-sdk-go/v2#WorkspaceRateLimit">WorkspaceRateLimit</a>], <a href="https://pkg.go.dev/builtin#error">error</a>)</code>

### Members

Response Types:

- <a href="https://pkg.go.dev/github.com/anthropics/anthropic-sdk-go/v2">anthropic</a>.<a href="https://pkg.go.dev/github.com/anthropics/anthropic-sdk-go/v2#OrganizationWorkspaceMemberRemoveResponse">OrganizationWorkspaceMemberRemoveResponse</a>

Methods:

- <code title="get /v1/organizations/workspaces/{workspace_id}/members/{user_id}">client.Organization.Workspaces.Members.<a href="https://pkg.go.dev/github.com/anthropics/anthropic-sdk-go/v2#OrganizationWorkspaceMemberService.Get">Get</a>(ctx <a href="https://pkg.go.dev/context">context</a>.<a href="https://pkg.go.dev/context#Context">Context</a>, userID <a href="https://pkg.go.dev/builtin#string">string</a>, query <a href="https://pkg.go.dev/github.com/anthropics/anthropic-sdk-go/v2">anthropic</a>.<a href="https://pkg.go.dev/github.com/anthropics/anthropic-sdk-go/v2#OrganizationWorkspaceMemberGetParams">OrganizationWorkspaceMemberGetParams</a>) (\*<a href="https://pkg.go.dev/github.com/anthropics/anthropic-sdk-go/v2">anthropic</a>.<a href="https://pkg.go.dev/github.com/anthropics/anthropic-sdk-go/v2#WorkspaceMember">WorkspaceMember</a>, <a href="https://pkg.go.dev/builtin#error">error</a>)</code>
- <code title="post /v1/organizations/workspaces/{workspace_id}/members/{user_id}">client.Organization.Workspaces.Members.<a href="https://pkg.go.dev/github.com/anthropics/anthropic-sdk-go/v2#OrganizationWorkspaceMemberService.Update">Update</a>(ctx <a href="https://pkg.go.dev/context">context</a>.<a href="https://pkg.go.dev/context#Context">Context</a>, userID <a href="https://pkg.go.dev/builtin#string">string</a>, params <a href="https://pkg.go.dev/github.com/anthropics/anthropic-sdk-go/v2">anthropic</a>.<a href="https://pkg.go.dev/github.com/anthropics/anthropic-sdk-go/v2#OrganizationWorkspaceMemberUpdateParams">OrganizationWorkspaceMemberUpdateParams</a>) (\*<a href="https://pkg.go.dev/github.com/anthropics/anthropic-sdk-go/v2">anthropic</a>.<a href="https://pkg.go.dev/github.com/anthropics/anthropic-sdk-go/v2#WorkspaceMember">WorkspaceMember</a>, <a href="https://pkg.go.dev/builtin#error">error</a>)</code>
- <code title="get /v1/organizations/workspaces/{workspace_id}/members">client.Organization.Workspaces.Members.<a href="https://pkg.go.dev/github.com/anthropics/anthropic-sdk-go/v2#OrganizationWorkspaceMemberService.List">List</a>(ctx <a href="https://pkg.go.dev/context">context</a>.<a href="https://pkg.go.dev/context#Context">Context</a>, workspaceID <a href="https://pkg.go.dev/builtin#string">string</a>, query <a href="https://pkg.go.dev/github.com/anthropics/anthropic-sdk-go/v2">anthropic</a>.<a href="https://pkg.go.dev/github.com/anthropics/anthropic-sdk-go/v2#OrganizationWorkspaceMemberListParams">OrganizationWorkspaceMemberListParams</a>) (\*<a href="https://pkg.go.dev/github.com/anthropics/anthropic-sdk-go/v2/packages/pagination">pagination</a>.<a href="https://pkg.go.dev/github.com/anthropics/anthropic-sdk-go/v2/packages/pagination#Page">Page</a>[<a href="https://pkg.go.dev/github.com/anthropics/anthropic-sdk-go/v2">anthropic</a>.<a href="https://pkg.go.dev/github.com/anthropics/anthropic-sdk-go/v2#WorkspaceMember">WorkspaceMember</a>], <a href="https://pkg.go.dev/builtin#error">error</a>)</code>
- <code title="post /v1/organizations/workspaces/{workspace_id}/members">client.Organization.Workspaces.Members.<a href="https://pkg.go.dev/github.com/anthropics/anthropic-sdk-go/v2#OrganizationWorkspaceMemberService.Add">Add</a>(ctx <a href="https://pkg.go.dev/context">context</a>.<a href="https://pkg.go.dev/context#Context">Context</a>, workspaceID <a href="https://pkg.go.dev/builtin#string">string</a>, body <a href="https://pkg.go.dev/github.com/anthropics/anthropic-sdk-go/v2">anthropic</a>.<a href="https://pkg.go.dev/github.com/anthropics/anthropic-sdk-go/v2#OrganizationWorkspaceMemberAddParams">OrganizationWorkspaceMemberAddParams</a>) (\*<a href="https://pkg.go.dev/github.com/anthropics/anthropic-sdk-go/v2">anthropic</a>.<a href="https://pkg.go.dev/github.com/anthropics/anthropic-sdk-go/v2#WorkspaceMember">WorkspaceMember</a>, <a href="https://pkg.go.dev/builtin#error">error</a>)</code>
- <code title="delete /v1/organizations/workspaces/{workspace_id}/members/{user_id}">client.Organization.Workspaces.Members.<a href="https://pkg.go.dev/github.com/anthropics/anthropic-sdk-go/v2#OrganizationWorkspaceMemberService.Remove">Remove</a>(ctx <a href="https://pkg.go.dev/context">context</a>.<a href="https://pkg.go.dev/context#Context">Context</a>, userID <a href="https://pkg.go.dev/builtin#string">string</a>, body <a href="https://pkg.go.dev/github.com/anthropics/anthropic-sdk-go/v2">anthropic</a>.<a href="https://pkg.go.dev/github.com/anthropics/anthropic-sdk-go/v2#OrganizationWorkspaceMemberRemoveParams">OrganizationWorkspaceMemberRemoveParams</a>) (\*<a href="https://pkg.go.dev/github.com/anthropics/anthropic-sdk-go/v2">anthropic</a>.<a href="https://pkg.go.dev/github.com/anthropics/anthropic-sdk-go/v2#OrganizationWorkspaceMemberRemoveResponse">OrganizationWorkspaceMemberRemoveResponse</a>, <a href="https://pkg.go.dev/builtin#error">error</a>)</code>

### ServiceAccounts

Response Types:

- <a href="https://pkg.go.dev/github.com/anthropics/anthropic-sdk-go/v2">anthropic</a>.<a href="https://pkg.go.dev/github.com/anthropics/anthropic-sdk-go/v2#OrganizationWorkspaceServiceAccountRemoveResponse">OrganizationWorkspaceServiceAccountRemoveResponse</a>

Methods:

- <code title="get /v1/organizations/workspaces/{workspace_id}/service_accounts/{service_account_id}">client.Organization.Workspaces.ServiceAccounts.<a href="https://pkg.go.dev/github.com/anthropics/anthropic-sdk-go/v2#OrganizationWorkspaceServiceAccountService.Get">Get</a>(ctx <a href="https://pkg.go.dev/context">context</a>.<a href="https://pkg.go.dev/context#Context">Context</a>, serviceAccountID <a href="https://pkg.go.dev/builtin#string">string</a>, query <a href="https://pkg.go.dev/github.com/anthropics/anthropic-sdk-go/v2">anthropic</a>.<a href="https://pkg.go.dev/github.com/anthropics/anthropic-sdk-go/v2#OrganizationWorkspaceServiceAccountGetParams">OrganizationWorkspaceServiceAccountGetParams</a>) (\*<a href="https://pkg.go.dev/github.com/anthropics/anthropic-sdk-go/v2">anthropic</a>.<a href="https://pkg.go.dev/github.com/anthropics/anthropic-sdk-go/v2#ServiceAccountWorkspaceMember">ServiceAccountWorkspaceMember</a>, <a href="https://pkg.go.dev/builtin#error">error</a>)</code>
- <code title="post /v1/organizations/workspaces/{workspace_id}/service_accounts/{service_account_id}">client.Organization.Workspaces.ServiceAccounts.<a href="https://pkg.go.dev/github.com/anthropics/anthropic-sdk-go/v2#OrganizationWorkspaceServiceAccountService.Update">Update</a>(ctx <a href="https://pkg.go.dev/context">context</a>.<a href="https://pkg.go.dev/context#Context">Context</a>, serviceAccountID <a href="https://pkg.go.dev/builtin#string">string</a>, params <a href="https://pkg.go.dev/github.com/anthropics/anthropic-sdk-go/v2">anthropic</a>.<a href="https://pkg.go.dev/github.com/anthropics/anthropic-sdk-go/v2#OrganizationWorkspaceServiceAccountUpdateParams">OrganizationWorkspaceServiceAccountUpdateParams</a>) (\*<a href="https://pkg.go.dev/github.com/anthropics/anthropic-sdk-go/v2">anthropic</a>.<a href="https://pkg.go.dev/github.com/anthropics/anthropic-sdk-go/v2#ServiceAccountWorkspaceMember">ServiceAccountWorkspaceMember</a>, <a href="https://pkg.go.dev/builtin#error">error</a>)</code>
- <code title="get /v1/organizations/workspaces/{workspace_id}/service_accounts">client.Organization.Workspaces.ServiceAccounts.<a href="https://pkg.go.dev/github.com/anthropics/anthropic-sdk-go/v2#OrganizationWorkspaceServiceAccountService.List">List</a>(ctx <a href="https://pkg.go.dev/context">context</a>.<a href="https://pkg.go.dev/context#Context">Context</a>, workspaceID <a href="https://pkg.go.dev/builtin#string">string</a>, query <a href="https://pkg.go.dev/github.com/anthropics/anthropic-sdk-go/v2">anthropic</a>.<a href="https://pkg.go.dev/github.com/anthropics/anthropic-sdk-go/v2#OrganizationWorkspaceServiceAccountListParams">OrganizationWorkspaceServiceAccountListParams</a>) (\*<a href="https://pkg.go.dev/github.com/anthropics/anthropic-sdk-go/v2/packages/pagination">pagination</a>.<a href="https://pkg.go.dev/github.com/anthropics/anthropic-sdk-go/v2/packages/pagination#PageCursor">PageCursor</a>[<a href="https://pkg.go.dev/github.com/anthropics/anthropic-sdk-go/v2">anthropic</a>.<a href="https://pkg.go.dev/github.com/anthropics/anthropic-sdk-go/v2#ServiceAccountWorkspaceMember">ServiceAccountWorkspaceMember</a>], <a href="https://pkg.go.dev/builtin#error">error</a>)</code>
- <code title="post /v1/organizations/workspaces/{workspace_id}/service_accounts">client.Organization.Workspaces.ServiceAccounts.<a href="https://pkg.go.dev/github.com/anthropics/anthropic-sdk-go/v2#OrganizationWorkspaceServiceAccountService.Add">Add</a>(ctx <a href="https://pkg.go.dev/context">context</a>.<a href="https://pkg.go.dev/context#Context">Context</a>, workspaceID <a href="https://pkg.go.dev/builtin#string">string</a>, body <a href="https://pkg.go.dev/github.com/anthropics/anthropic-sdk-go/v2">anthropic</a>.<a href="https://pkg.go.dev/github.com/anthropics/anthropic-sdk-go/v2#OrganizationWorkspaceServiceAccountAddParams">OrganizationWorkspaceServiceAccountAddParams</a>) (\*<a href="https://pkg.go.dev/github.com/anthropics/anthropic-sdk-go/v2">anthropic</a>.<a href="https://pkg.go.dev/github.com/anthropics/anthropic-sdk-go/v2#ServiceAccountWorkspaceMember">ServiceAccountWorkspaceMember</a>, <a href="https://pkg.go.dev/builtin#error">error</a>)</code>
- <code title="delete /v1/organizations/workspaces/{workspace_id}/service_accounts/{service_account_id}">client.Organization.Workspaces.ServiceAccounts.<a href="https://pkg.go.dev/github.com/anthropics/anthropic-sdk-go/v2#OrganizationWorkspaceServiceAccountService.Remove">Remove</a>(ctx <a href="https://pkg.go.dev/context">context</a>.<a href="https://pkg.go.dev/context#Context">Context</a>, serviceAccountID <a href="https://pkg.go.dev/builtin#string">string</a>, body <a href="https://pkg.go.dev/github.com/anthropics/anthropic-sdk-go/v2">anthropic</a>.<a href="https://pkg.go.dev/github.com/anthropics/anthropic-sdk-go/v2#OrganizationWorkspaceServiceAccountRemoveParams">OrganizationWorkspaceServiceAccountRemoveParams</a>) (\*<a href="https://pkg.go.dev/github.com/anthropics/anthropic-sdk-go/v2">anthropic</a>.<a href="https://pkg.go.dev/github.com/anthropics/anthropic-sdk-go/v2#OrganizationWorkspaceServiceAccountRemoveResponse">OrganizationWorkspaceServiceAccountRemoveResponse</a>, <a href="https://pkg.go.dev/builtin#error">error</a>)</code>

## RateLimits

Response Types:

- <a href="https://pkg.go.dev/github.com/anthropics/anthropic-sdk-go/v2">anthropic</a>.<a href="https://pkg.go.dev/github.com/anthropics/anthropic-sdk-go/v2#OrganizationRateLimit">OrganizationRateLimit</a>
- <a href="https://pkg.go.dev/github.com/anthropics/anthropic-sdk-go/v2">anthropic</a>.<a href="https://pkg.go.dev/github.com/anthropics/anthropic-sdk-go/v2#OrganizationRateLimitBatchGroup">OrganizationRateLimitBatchGroup</a>
- <a href="https://pkg.go.dev/github.com/anthropics/anthropic-sdk-go/v2">anthropic</a>.<a href="https://pkg.go.dev/github.com/anthropics/anthropic-sdk-go/v2#OrganizationRateLimitFilesGroup">OrganizationRateLimitFilesGroup</a>
- <a href="https://pkg.go.dev/github.com/anthropics/anthropic-sdk-go/v2">anthropic</a>.<a href="https://pkg.go.dev/github.com/anthropics/anthropic-sdk-go/v2#OrganizationRateLimitModelGroup">OrganizationRateLimitModelGroup</a>
- <a href="https://pkg.go.dev/github.com/anthropics/anthropic-sdk-go/v2">anthropic</a>.<a href="https://pkg.go.dev/github.com/anthropics/anthropic-sdk-go/v2#OrganizationRateLimitSkillsGroup">OrganizationRateLimitSkillsGroup</a>
- <a href="https://pkg.go.dev/github.com/anthropics/anthropic-sdk-go/v2">anthropic</a>.<a href="https://pkg.go.dev/github.com/anthropics/anthropic-sdk-go/v2#OrganizationRateLimitTokenCountGroup">OrganizationRateLimitTokenCountGroup</a>
- <a href="https://pkg.go.dev/github.com/anthropics/anthropic-sdk-go/v2">anthropic</a>.<a href="https://pkg.go.dev/github.com/anthropics/anthropic-sdk-go/v2#OrganizationRateLimitValue">OrganizationRateLimitValue</a>
- <a href="https://pkg.go.dev/github.com/anthropics/anthropic-sdk-go/v2">anthropic</a>.<a href="https://pkg.go.dev/github.com/anthropics/anthropic-sdk-go/v2#OrganizationRateLimitWebSearchGroup">OrganizationRateLimitWebSearchGroup</a>

Methods:

- <code title="get /v1/organizations/rate_limits">client.Organization.RateLimits.<a href="https://pkg.go.dev/github.com/anthropics/anthropic-sdk-go/v2#OrganizationRateLimitService.List">List</a>(ctx <a href="https://pkg.go.dev/context">context</a>.<a href="https://pkg.go.dev/context#Context">Context</a>, query <a href="https://pkg.go.dev/github.com/anthropics/anthropic-sdk-go/v2">anthropic</a>.<a href="https://pkg.go.dev/github.com/anthropics/anthropic-sdk-go/v2#OrganizationRateLimitListParams">OrganizationRateLimitListParams</a>) (\*<a href="https://pkg.go.dev/github.com/anthropics/anthropic-sdk-go/v2/packages/pagination">pagination</a>.<a href="https://pkg.go.dev/github.com/anthropics/anthropic-sdk-go/v2/packages/pagination#PageCursor">PageCursor</a>[<a href="https://pkg.go.dev/github.com/anthropics/anthropic-sdk-go/v2">anthropic</a>.<a href="https://pkg.go.dev/github.com/anthropics/anthropic-sdk-go/v2#OrganizationRateLimit">OrganizationRateLimit</a>], <a href="https://pkg.go.dev/builtin#error">error</a>)</code>

## ComplianceSettings

Params Types:

- <a href="https://pkg.go.dev/github.com/anthropics/anthropic-sdk-go/v2">anthropic</a>.<a href="https://pkg.go.dev/github.com/anthropics/anthropic-sdk-go/v2#ComplianceSettingsStateDisabledParam">ComplianceSettingsStateDisabledParam</a>
- <a href="https://pkg.go.dev/github.com/anthropics/anthropic-sdk-go/v2">anthropic</a>.<a href="https://pkg.go.dev/github.com/anthropics/anthropic-sdk-go/v2#ComplianceSettingsStateEnabledParam">ComplianceSettingsStateEnabledParam</a>
- <a href="https://pkg.go.dev/github.com/anthropics/anthropic-sdk-go/v2">anthropic</a>.<a href="https://pkg.go.dev/github.com/anthropics/anthropic-sdk-go/v2#ComplianceSettingsStateParamUnion">ComplianceSettingsStateParamUnion</a>

Response Types:

- <a href="https://pkg.go.dev/github.com/anthropics/anthropic-sdk-go/v2">anthropic</a>.<a href="https://pkg.go.dev/github.com/anthropics/anthropic-sdk-go/v2#ComplianceAPIInUseErrorDetails">ComplianceAPIInUseErrorDetails</a>
- <a href="https://pkg.go.dev/github.com/anthropics/anthropic-sdk-go/v2">anthropic</a>.<a href="https://pkg.go.dev/github.com/anthropics/anthropic-sdk-go/v2#ComplianceSettingsStateUnion">ComplianceSettingsStateUnion</a>
- <a href="https://pkg.go.dev/github.com/anthropics/anthropic-sdk-go/v2">anthropic</a>.<a href="https://pkg.go.dev/github.com/anthropics/anthropic-sdk-go/v2#ComplianceSettingsStateDisabled">ComplianceSettingsStateDisabled</a>
- <a href="https://pkg.go.dev/github.com/anthropics/anthropic-sdk-go/v2">anthropic</a>.<a href="https://pkg.go.dev/github.com/anthropics/anthropic-sdk-go/v2#ComplianceSettingsStateEnabled">ComplianceSettingsStateEnabled</a>
- <a href="https://pkg.go.dev/github.com/anthropics/anthropic-sdk-go/v2">anthropic</a>.<a href="https://pkg.go.dev/github.com/anthropics/anthropic-sdk-go/v2#OrganizationComplianceSettings">OrganizationComplianceSettings</a>

Methods:

- <code title="get /v1/organizations/compliance_settings">client.Organization.ComplianceSettings.<a href="https://pkg.go.dev/github.com/anthropics/anthropic-sdk-go/v2#OrganizationComplianceSettingService.Get">Get</a>(ctx <a href="https://pkg.go.dev/context">context</a>.<a href="https://pkg.go.dev/context#Context">Context</a>) (\*<a href="https://pkg.go.dev/github.com/anthropics/anthropic-sdk-go/v2">anthropic</a>.<a href="https://pkg.go.dev/github.com/anthropics/anthropic-sdk-go/v2#OrganizationComplianceSettings">OrganizationComplianceSettings</a>, <a href="https://pkg.go.dev/builtin#error">error</a>)</code>
- <code title="post /v1/organizations/compliance_settings">client.Organization.ComplianceSettings.<a href="https://pkg.go.dev/github.com/anthropics/anthropic-sdk-go/v2#OrganizationComplianceSettingService.Update">Update</a>(ctx <a href="https://pkg.go.dev/context">context</a>.<a href="https://pkg.go.dev/context#Context">Context</a>, body <a href="https://pkg.go.dev/github.com/anthropics/anthropic-sdk-go/v2">anthropic</a>.<a href="https://pkg.go.dev/github.com/anthropics/anthropic-sdk-go/v2#OrganizationComplianceSettingUpdateParams">OrganizationComplianceSettingUpdateParams</a>) (\*<a href="https://pkg.go.dev/github.com/anthropics/anthropic-sdk-go/v2">anthropic</a>.<a href="https://pkg.go.dev/github.com/anthropics/anthropic-sdk-go/v2#OrganizationComplianceSettings">OrganizationComplianceSettings</a>, <a href="https://pkg.go.dev/builtin#error">error</a>)</code>

## Analytics

Params Types:

- <a href="https://pkg.go.dev/github.com/anthropics/anthropic-sdk-go/v2">anthropic</a>.<a href="https://pkg.go.dev/github.com/anthropics/anthropic-sdk-go/v2#AnalyticsArtifactGroupBy">AnalyticsArtifactGroupBy</a>
- <a href="https://pkg.go.dev/github.com/anthropics/anthropic-sdk-go/v2">anthropic</a>.<a href="https://pkg.go.dev/github.com/anthropics/anthropic-sdk-go/v2#AnalyticsConnectorGroupBy">AnalyticsConnectorGroupBy</a>
- <a href="https://pkg.go.dev/github.com/anthropics/anthropic-sdk-go/v2">anthropic</a>.<a href="https://pkg.go.dev/github.com/anthropics/anthropic-sdk-go/v2#AnalyticsOrder">AnalyticsOrder</a>
- <a href="https://pkg.go.dev/github.com/anthropics/anthropic-sdk-go/v2">anthropic</a>.<a href="https://pkg.go.dev/github.com/anthropics/anthropic-sdk-go/v2#AnalyticsPluginGroupBy">AnalyticsPluginGroupBy</a>
- <a href="https://pkg.go.dev/github.com/anthropics/anthropic-sdk-go/v2">anthropic</a>.<a href="https://pkg.go.dev/github.com/anthropics/anthropic-sdk-go/v2#AnalyticsProjectGroupBy">AnalyticsProjectGroupBy</a>
- <a href="https://pkg.go.dev/github.com/anthropics/anthropic-sdk-go/v2">anthropic</a>.<a href="https://pkg.go.dev/github.com/anthropics/anthropic-sdk-go/v2#AnalyticsSkillGroupBy">AnalyticsSkillGroupBy</a>
- <a href="https://pkg.go.dev/github.com/anthropics/anthropic-sdk-go/v2">anthropic</a>.<a href="https://pkg.go.dev/github.com/anthropics/anthropic-sdk-go/v2#AnalyticsUserGroupBy">AnalyticsUserGroupBy</a>

Response Types:

- <a href="https://pkg.go.dev/github.com/anthropics/anthropic-sdk-go/v2">anthropic</a>.<a href="https://pkg.go.dev/github.com/anthropics/anthropic-sdk-go/v2#AnalyticsArtifactActivity">AnalyticsArtifactActivity</a>
- <a href="https://pkg.go.dev/github.com/anthropics/anthropic-sdk-go/v2">anthropic</a>.<a href="https://pkg.go.dev/github.com/anthropics/anthropic-sdk-go/v2#AnalyticsChatCoworkUnifiedChatMetrics">AnalyticsChatCoworkUnifiedChatMetrics</a>
- <a href="https://pkg.go.dev/github.com/anthropics/anthropic-sdk-go/v2">anthropic</a>.<a href="https://pkg.go.dev/github.com/anthropics/anthropic-sdk-go/v2#AnalyticsChatCoworkUnifiedMetrics">AnalyticsChatCoworkUnifiedMetrics</a>
- <a href="https://pkg.go.dev/github.com/anthropics/anthropic-sdk-go/v2">anthropic</a>.<a href="https://pkg.go.dev/github.com/anthropics/anthropic-sdk-go/v2#AnalyticsChatCoworkUnifiedSessionsMetrics">AnalyticsChatCoworkUnifiedSessionsMetrics</a>
- <a href="https://pkg.go.dev/github.com/anthropics/anthropic-sdk-go/v2">anthropic</a>.<a href="https://pkg.go.dev/github.com/anthropics/anthropic-sdk-go/v2#AnalyticsChatMetrics">AnalyticsChatMetrics</a>
- <a href="https://pkg.go.dev/github.com/anthropics/anthropic-sdk-go/v2">anthropic</a>.<a href="https://pkg.go.dev/github.com/anthropics/anthropic-sdk-go/v2#AnalyticsClaudeCodeMetrics">AnalyticsClaudeCodeMetrics</a>
- <a href="https://pkg.go.dev/github.com/anthropics/anthropic-sdk-go/v2">anthropic</a>.<a href="https://pkg.go.dev/github.com/anthropics/anthropic-sdk-go/v2#AnalyticsClaudeTagMetrics">AnalyticsClaudeTagMetrics</a>
- <a href="https://pkg.go.dev/github.com/anthropics/anthropic-sdk-go/v2">anthropic</a>.<a href="https://pkg.go.dev/github.com/anthropics/anthropic-sdk-go/v2#AnalyticsConnectorActivity">AnalyticsConnectorActivity</a>
- <a href="https://pkg.go.dev/github.com/anthropics/anthropic-sdk-go/v2">anthropic</a>.<a href="https://pkg.go.dev/github.com/anthropics/anthropic-sdk-go/v2#AnalyticsConnectorChatCoworkUnifiedChatMetrics">AnalyticsConnectorChatCoworkUnifiedChatMetrics</a>
- <a href="https://pkg.go.dev/github.com/anthropics/anthropic-sdk-go/v2">anthropic</a>.<a href="https://pkg.go.dev/github.com/anthropics/anthropic-sdk-go/v2#AnalyticsConnectorChatCoworkUnifiedMetrics">AnalyticsConnectorChatCoworkUnifiedMetrics</a>
- <a href="https://pkg.go.dev/github.com/anthropics/anthropic-sdk-go/v2">anthropic</a>.<a href="https://pkg.go.dev/github.com/anthropics/anthropic-sdk-go/v2#AnalyticsConnectorChatCoworkUnifiedSessionsMetrics">AnalyticsConnectorChatCoworkUnifiedSessionsMetrics</a>
- <a href="https://pkg.go.dev/github.com/anthropics/anthropic-sdk-go/v2">anthropic</a>.<a href="https://pkg.go.dev/github.com/anthropics/anthropic-sdk-go/v2#AnalyticsConnectorChatMetrics">AnalyticsConnectorChatMetrics</a>
- <a href="https://pkg.go.dev/github.com/anthropics/anthropic-sdk-go/v2">anthropic</a>.<a href="https://pkg.go.dev/github.com/anthropics/anthropic-sdk-go/v2#AnalyticsConnectorClaudeCodeMetrics">AnalyticsConnectorClaudeCodeMetrics</a>
- <a href="https://pkg.go.dev/github.com/anthropics/anthropic-sdk-go/v2">anthropic</a>.<a href="https://pkg.go.dev/github.com/anthropics/anthropic-sdk-go/v2#AnalyticsConnectorCoworkMetrics">AnalyticsConnectorCoworkMetrics</a>
- <a href="https://pkg.go.dev/github.com/anthropics/anthropic-sdk-go/v2">anthropic</a>.<a href="https://pkg.go.dev/github.com/anthropics/anthropic-sdk-go/v2#AnalyticsConnectorOfficeMetrics">AnalyticsConnectorOfficeMetrics</a>
- <a href="https://pkg.go.dev/github.com/anthropics/anthropic-sdk-go/v2">anthropic</a>.<a href="https://pkg.go.dev/github.com/anthropics/anthropic-sdk-go/v2#AnalyticsConnectorOfficeProductMetrics">AnalyticsConnectorOfficeProductMetrics</a>
- <a href="https://pkg.go.dev/github.com/anthropics/anthropic-sdk-go/v2">anthropic</a>.<a href="https://pkg.go.dev/github.com/anthropics/anthropic-sdk-go/v2#AnalyticsCoreCodeMetrics">AnalyticsCoreCodeMetrics</a>
- <a href="https://pkg.go.dev/github.com/anthropics/anthropic-sdk-go/v2">anthropic</a>.<a href="https://pkg.go.dev/github.com/anthropics/anthropic-sdk-go/v2#AnalyticsCoworkMetrics">AnalyticsCoworkMetrics</a>
- <a href="https://pkg.go.dev/github.com/anthropics/anthropic-sdk-go/v2">anthropic</a>.<a href="https://pkg.go.dev/github.com/anthropics/anthropic-sdk-go/v2#AnalyticsDesignMetrics">AnalyticsDesignMetrics</a>
- <a href="https://pkg.go.dev/github.com/anthropics/anthropic-sdk-go/v2">anthropic</a>.<a href="https://pkg.go.dev/github.com/anthropics/anthropic-sdk-go/v2#AnalyticsLinesOfCode">AnalyticsLinesOfCode</a>
- <a href="https://pkg.go.dev/github.com/anthropics/anthropic-sdk-go/v2">anthropic</a>.<a href="https://pkg.go.dev/github.com/anthropics/anthropic-sdk-go/v2#AnalyticsOfficeMetrics">AnalyticsOfficeMetrics</a>
- <a href="https://pkg.go.dev/github.com/anthropics/anthropic-sdk-go/v2">anthropic</a>.<a href="https://pkg.go.dev/github.com/anthropics/anthropic-sdk-go/v2#AnalyticsOfficeProductMetrics">AnalyticsOfficeProductMetrics</a>
- <a href="https://pkg.go.dev/github.com/anthropics/anthropic-sdk-go/v2">anthropic</a>.<a href="https://pkg.go.dev/github.com/anthropics/anthropic-sdk-go/v2#AnalyticsPluginActivity">AnalyticsPluginActivity</a>
- <a href="https://pkg.go.dev/github.com/anthropics/anthropic-sdk-go/v2">anthropic</a>.<a href="https://pkg.go.dev/github.com/anthropics/anthropic-sdk-go/v2#AnalyticsPluginChatCoworkUnifiedMetrics">AnalyticsPluginChatCoworkUnifiedMetrics</a>
- <a href="https://pkg.go.dev/github.com/anthropics/anthropic-sdk-go/v2">anthropic</a>.<a href="https://pkg.go.dev/github.com/anthropics/anthropic-sdk-go/v2#AnalyticsPluginClaudeCodeMetrics">AnalyticsPluginClaudeCodeMetrics</a>
- <a href="https://pkg.go.dev/github.com/anthropics/anthropic-sdk-go/v2">anthropic</a>.<a href="https://pkg.go.dev/github.com/anthropics/anthropic-sdk-go/v2#AnalyticsPluginCoworkMetrics">AnalyticsPluginCoworkMetrics</a>
- <a href="https://pkg.go.dev/github.com/anthropics/anthropic-sdk-go/v2">anthropic</a>.<a href="https://pkg.go.dev/github.com/anthropics/anthropic-sdk-go/v2#AnalyticsProjectActivity">AnalyticsProjectActivity</a>
- <a href="https://pkg.go.dev/github.com/anthropics/anthropic-sdk-go/v2">anthropic</a>.<a href="https://pkg.go.dev/github.com/anthropics/anthropic-sdk-go/v2#AnalyticsScienceMetrics">AnalyticsScienceMetrics</a>
- <a href="https://pkg.go.dev/github.com/anthropics/anthropic-sdk-go/v2">anthropic</a>.<a href="https://pkg.go.dev/github.com/anthropics/anthropic-sdk-go/v2#AnalyticsSingleDayActivitySummary">AnalyticsSingleDayActivitySummary</a>
- <a href="https://pkg.go.dev/github.com/anthropics/anthropic-sdk-go/v2">anthropic</a>.<a href="https://pkg.go.dev/github.com/anthropics/anthropic-sdk-go/v2#AnalyticsSkillActivity">AnalyticsSkillActivity</a>
- <a href="https://pkg.go.dev/github.com/anthropics/anthropic-sdk-go/v2">anthropic</a>.<a href="https://pkg.go.dev/github.com/anthropics/anthropic-sdk-go/v2#AnalyticsSkillChatCoworkUnifiedChatMetrics">AnalyticsSkillChatCoworkUnifiedChatMetrics</a>
- <a href="https://pkg.go.dev/github.com/anthropics/anthropic-sdk-go/v2">anthropic</a>.<a href="https://pkg.go.dev/github.com/anthropics/anthropic-sdk-go/v2#AnalyticsSkillChatCoworkUnifiedMetrics">AnalyticsSkillChatCoworkUnifiedMetrics</a>
- <a href="https://pkg.go.dev/github.com/anthropics/anthropic-sdk-go/v2">anthropic</a>.<a href="https://pkg.go.dev/github.com/anthropics/anthropic-sdk-go/v2#AnalyticsSkillChatCoworkUnifiedSessionsMetrics">AnalyticsSkillChatCoworkUnifiedSessionsMetrics</a>
- <a href="https://pkg.go.dev/github.com/anthropics/anthropic-sdk-go/v2">anthropic</a>.<a href="https://pkg.go.dev/github.com/anthropics/anthropic-sdk-go/v2#AnalyticsSkillChatMetrics">AnalyticsSkillChatMetrics</a>
- <a href="https://pkg.go.dev/github.com/anthropics/anthropic-sdk-go/v2">anthropic</a>.<a href="https://pkg.go.dev/github.com/anthropics/anthropic-sdk-go/v2#AnalyticsSkillClaudeCodeMetrics">AnalyticsSkillClaudeCodeMetrics</a>
- <a href="https://pkg.go.dev/github.com/anthropics/anthropic-sdk-go/v2">anthropic</a>.<a href="https://pkg.go.dev/github.com/anthropics/anthropic-sdk-go/v2#AnalyticsSkillCoworkMetrics">AnalyticsSkillCoworkMetrics</a>
- <a href="https://pkg.go.dev/github.com/anthropics/anthropic-sdk-go/v2">anthropic</a>.<a href="https://pkg.go.dev/github.com/anthropics/anthropic-sdk-go/v2#AnalyticsSkillOfficeMetrics">AnalyticsSkillOfficeMetrics</a>
- <a href="https://pkg.go.dev/github.com/anthropics/anthropic-sdk-go/v2">anthropic</a>.<a href="https://pkg.go.dev/github.com/anthropics/anthropic-sdk-go/v2#AnalyticsSkillOfficeProductMetrics">AnalyticsSkillOfficeProductMetrics</a>
- <a href="https://pkg.go.dev/github.com/anthropics/anthropic-sdk-go/v2">anthropic</a>.<a href="https://pkg.go.dev/github.com/anthropics/anthropic-sdk-go/v2#AnalyticsToolActionCounts">AnalyticsToolActionCounts</a>
- <a href="https://pkg.go.dev/github.com/anthropics/anthropic-sdk-go/v2">anthropic</a>.<a href="https://pkg.go.dev/github.com/anthropics/anthropic-sdk-go/v2#AnalyticsToolActions">AnalyticsToolActions</a>
- <a href="https://pkg.go.dev/github.com/anthropics/anthropic-sdk-go/v2">anthropic</a>.<a href="https://pkg.go.dev/github.com/anthropics/anthropic-sdk-go/v2#AnalyticsUser">AnalyticsUser</a>
- <a href="https://pkg.go.dev/github.com/anthropics/anthropic-sdk-go/v2">anthropic</a>.<a href="https://pkg.go.dev/github.com/anthropics/anthropic-sdk-go/v2#AnalyticsUserActivity">AnalyticsUserActivity</a>

### Summaries

Methods:

- <code title="get /v1/organizations/analytics/summaries">client.Organization.Analytics.Summaries.<a href="https://pkg.go.dev/github.com/anthropics/anthropic-sdk-go/v2#OrganizationAnalyticsSummaryService.List">List</a>(ctx <a href="https://pkg.go.dev/context">context</a>.<a href="https://pkg.go.dev/context#Context">Context</a>, query <a href="https://pkg.go.dev/github.com/anthropics/anthropic-sdk-go/v2">anthropic</a>.<a href="https://pkg.go.dev/github.com/anthropics/anthropic-sdk-go/v2#OrganizationAnalyticsSummaryListParams">OrganizationAnalyticsSummaryListParams</a>) (\*<a href="https://pkg.go.dev/github.com/anthropics/anthropic-sdk-go/v2/packages/pagination">pagination</a>.<a href="https://pkg.go.dev/github.com/anthropics/anthropic-sdk-go/v2/packages/pagination#PageCursor">PageCursor</a>[<a href="https://pkg.go.dev/github.com/anthropics/anthropic-sdk-go/v2">anthropic</a>.<a href="https://pkg.go.dev/github.com/anthropics/anthropic-sdk-go/v2#AnalyticsSingleDayActivitySummary">AnalyticsSingleDayActivitySummary</a>], <a href="https://pkg.go.dev/builtin#error">error</a>)</code>

### Users

Methods:

- <code title="get /v1/organizations/analytics/users">client.Organization.Analytics.Users.<a href="https://pkg.go.dev/github.com/anthropics/anthropic-sdk-go/v2#OrganizationAnalyticsUserService.List">List</a>(ctx <a href="https://pkg.go.dev/context">context</a>.<a href="https://pkg.go.dev/context#Context">Context</a>, query <a href="https://pkg.go.dev/github.com/anthropics/anthropic-sdk-go/v2">anthropic</a>.<a href="https://pkg.go.dev/github.com/anthropics/anthropic-sdk-go/v2#OrganizationAnalyticsUserListParams">OrganizationAnalyticsUserListParams</a>) (\*<a href="https://pkg.go.dev/github.com/anthropics/anthropic-sdk-go/v2/packages/pagination">pagination</a>.<a href="https://pkg.go.dev/github.com/anthropics/anthropic-sdk-go/v2/packages/pagination#PageCursor">PageCursor</a>[<a href="https://pkg.go.dev/github.com/anthropics/anthropic-sdk-go/v2">anthropic</a>.<a href="https://pkg.go.dev/github.com/anthropics/anthropic-sdk-go/v2#AnalyticsUserActivity">AnalyticsUserActivity</a>], <a href="https://pkg.go.dev/builtin#error">error</a>)</code>

### Apps

#### Chat

##### Projects

Methods:

- <code title="get /v1/organizations/analytics/apps/chat/projects">client.Organization.Analytics.Apps.Chat.Projects.<a href="https://pkg.go.dev/github.com/anthropics/anthropic-sdk-go/v2#OrganizationAnalyticsAppChatProjectService.List">List</a>(ctx <a href="https://pkg.go.dev/context">context</a>.<a href="https://pkg.go.dev/context#Context">Context</a>, query <a href="https://pkg.go.dev/github.com/anthropics/anthropic-sdk-go/v2">anthropic</a>.<a href="https://pkg.go.dev/github.com/anthropics/anthropic-sdk-go/v2#OrganizationAnalyticsAppChatProjectListParams">OrganizationAnalyticsAppChatProjectListParams</a>) (\*<a href="https://pkg.go.dev/github.com/anthropics/anthropic-sdk-go/v2/packages/pagination">pagination</a>.<a href="https://pkg.go.dev/github.com/anthropics/anthropic-sdk-go/v2/packages/pagination#PageCursor">PageCursor</a>[<a href="https://pkg.go.dev/github.com/anthropics/anthropic-sdk-go/v2">anthropic</a>.<a href="https://pkg.go.dev/github.com/anthropics/anthropic-sdk-go/v2#AnalyticsProjectActivity">AnalyticsProjectActivity</a>], <a href="https://pkg.go.dev/builtin#error">error</a>)</code>

### Connectors

Methods:

- <code title="get /v1/organizations/analytics/connectors">client.Organization.Analytics.Connectors.<a href="https://pkg.go.dev/github.com/anthropics/anthropic-sdk-go/v2#OrganizationAnalyticsConnectorService.List">List</a>(ctx <a href="https://pkg.go.dev/context">context</a>.<a href="https://pkg.go.dev/context#Context">Context</a>, query <a href="https://pkg.go.dev/github.com/anthropics/anthropic-sdk-go/v2">anthropic</a>.<a href="https://pkg.go.dev/github.com/anthropics/anthropic-sdk-go/v2#OrganizationAnalyticsConnectorListParams">OrganizationAnalyticsConnectorListParams</a>) (\*<a href="https://pkg.go.dev/github.com/anthropics/anthropic-sdk-go/v2/packages/pagination">pagination</a>.<a href="https://pkg.go.dev/github.com/anthropics/anthropic-sdk-go/v2/packages/pagination#PageCursor">PageCursor</a>[<a href="https://pkg.go.dev/github.com/anthropics/anthropic-sdk-go/v2">anthropic</a>.<a href="https://pkg.go.dev/github.com/anthropics/anthropic-sdk-go/v2#AnalyticsConnectorActivity">AnalyticsConnectorActivity</a>], <a href="https://pkg.go.dev/builtin#error">error</a>)</code>

### Plugins

Methods:

- <code title="get /v1/organizations/analytics/plugins">client.Organization.Analytics.Plugins.<a href="https://pkg.go.dev/github.com/anthropics/anthropic-sdk-go/v2#OrganizationAnalyticsPluginService.List">List</a>(ctx <a href="https://pkg.go.dev/context">context</a>.<a href="https://pkg.go.dev/context#Context">Context</a>, query <a href="https://pkg.go.dev/github.com/anthropics/anthropic-sdk-go/v2">anthropic</a>.<a href="https://pkg.go.dev/github.com/anthropics/anthropic-sdk-go/v2#OrganizationAnalyticsPluginListParams">OrganizationAnalyticsPluginListParams</a>) (\*<a href="https://pkg.go.dev/github.com/anthropics/anthropic-sdk-go/v2/packages/pagination">pagination</a>.<a href="https://pkg.go.dev/github.com/anthropics/anthropic-sdk-go/v2/packages/pagination#PageCursor">PageCursor</a>[<a href="https://pkg.go.dev/github.com/anthropics/anthropic-sdk-go/v2">anthropic</a>.<a href="https://pkg.go.dev/github.com/anthropics/anthropic-sdk-go/v2#AnalyticsPluginActivity">AnalyticsPluginActivity</a>], <a href="https://pkg.go.dev/builtin#error">error</a>)</code>

### Skills

Methods:

- <code title="get /v1/organizations/analytics/skills">client.Organization.Analytics.Skills.<a href="https://pkg.go.dev/github.com/anthropics/anthropic-sdk-go/v2#OrganizationAnalyticsSkillService.List">List</a>(ctx <a href="https://pkg.go.dev/context">context</a>.<a href="https://pkg.go.dev/context#Context">Context</a>, query <a href="https://pkg.go.dev/github.com/anthropics/anthropic-sdk-go/v2">anthropic</a>.<a href="https://pkg.go.dev/github.com/anthropics/anthropic-sdk-go/v2#OrganizationAnalyticsSkillListParams">OrganizationAnalyticsSkillListParams</a>) (\*<a href="https://pkg.go.dev/github.com/anthropics/anthropic-sdk-go/v2/packages/pagination">pagination</a>.<a href="https://pkg.go.dev/github.com/anthropics/anthropic-sdk-go/v2/packages/pagination#PageCursor">PageCursor</a>[<a href="https://pkg.go.dev/github.com/anthropics/anthropic-sdk-go/v2">anthropic</a>.<a href="https://pkg.go.dev/github.com/anthropics/anthropic-sdk-go/v2#AnalyticsSkillActivity">AnalyticsSkillActivity</a>], <a href="https://pkg.go.dev/builtin#error">error</a>)</code>

### Artifacts

Methods:

- <code title="get /v1/organizations/analytics/artifacts">client.Organization.Analytics.Artifacts.<a href="https://pkg.go.dev/github.com/anthropics/anthropic-sdk-go/v2#OrganizationAnalyticsArtifactService.List">List</a>(ctx <a href="https://pkg.go.dev/context">context</a>.<a href="https://pkg.go.dev/context#Context">Context</a>, query <a href="https://pkg.go.dev/github.com/anthropics/anthropic-sdk-go/v2">anthropic</a>.<a href="https://pkg.go.dev/github.com/anthropics/anthropic-sdk-go/v2#OrganizationAnalyticsArtifactListParams">OrganizationAnalyticsArtifactListParams</a>) (\*<a href="https://pkg.go.dev/github.com/anthropics/anthropic-sdk-go/v2/packages/pagination">pagination</a>.<a href="https://pkg.go.dev/github.com/anthropics/anthropic-sdk-go/v2/packages/pagination#PageCursor">PageCursor</a>[<a href="https://pkg.go.dev/github.com/anthropics/anthropic-sdk-go/v2">anthropic</a>.<a href="https://pkg.go.dev/github.com/anthropics/anthropic-sdk-go/v2#AnalyticsArtifactActivity">AnalyticsArtifactActivity</a>], <a href="https://pkg.go.dev/builtin#error">error</a>)</code>

## SpendLimits

Params Types:

- <a href="https://pkg.go.dev/github.com/anthropics/anthropic-sdk-go/v2">anthropic</a>.<a href="https://pkg.go.dev/github.com/anthropics/anthropic-sdk-go/v2#SpendLimitPeriod">SpendLimitPeriod</a>

Response Types:

- <a href="https://pkg.go.dev/github.com/anthropics/anthropic-sdk-go/v2">anthropic</a>.<a href="https://pkg.go.dev/github.com/anthropics/anthropic-sdk-go/v2#SpendLimit">SpendLimit</a>
- <a href="https://pkg.go.dev/github.com/anthropics/anthropic-sdk-go/v2">anthropic</a>.<a href="https://pkg.go.dev/github.com/anthropics/anthropic-sdk-go/v2#SpendLimitAutoRaise">SpendLimitAutoRaise</a>
- <a href="https://pkg.go.dev/github.com/anthropics/anthropic-sdk-go/v2">anthropic</a>.<a href="https://pkg.go.dev/github.com/anthropics/anthropic-sdk-go/v2#SpendLimitAutoRaiseRevertsToUnion">SpendLimitAutoRaiseRevertsToUnion</a>
- <a href="https://pkg.go.dev/github.com/anthropics/anthropic-sdk-go/v2">anthropic</a>.<a href="https://pkg.go.dev/github.com/anthropics/anthropic-sdk-go/v2#SpendLimitAutoRaiseRevertsToAmount">SpendLimitAutoRaiseRevertsToAmount</a>
- <a href="https://pkg.go.dev/github.com/anthropics/anthropic-sdk-go/v2">anthropic</a>.<a href="https://pkg.go.dev/github.com/anthropics/anthropic-sdk-go/v2#SpendLimitAutoRaiseRevertsToInherited">SpendLimitAutoRaiseRevertsToInherited</a>
- <a href="https://pkg.go.dev/github.com/anthropics/anthropic-sdk-go/v2">anthropic</a>.<a href="https://pkg.go.dev/github.com/anthropics/anthropic-sdk-go/v2#SpendLimitOrganizationScope">SpendLimitOrganizationScope</a>
- <a href="https://pkg.go.dev/github.com/anthropics/anthropic-sdk-go/v2">anthropic</a>.<a href="https://pkg.go.dev/github.com/anthropics/anthropic-sdk-go/v2#SpendLimitOrganizationServiceScope">SpendLimitOrganizationServiceScope</a>
- <a href="https://pkg.go.dev/github.com/anthropics/anthropic-sdk-go/v2">anthropic</a>.<a href="https://pkg.go.dev/github.com/anthropics/anthropic-sdk-go/v2#SpendLimitPeriod">SpendLimitPeriod</a>
- <a href="https://pkg.go.dev/github.com/anthropics/anthropic-sdk-go/v2">anthropic</a>.<a href="https://pkg.go.dev/github.com/anthropics/anthropic-sdk-go/v2#SpendLimitRBACGroupScope">SpendLimitRBACGroupScope</a>
- <a href="https://pkg.go.dev/github.com/anthropics/anthropic-sdk-go/v2">anthropic</a>.<a href="https://pkg.go.dev/github.com/anthropics/anthropic-sdk-go/v2#SpendLimitScopedAPIKeyActor">SpendLimitScopedAPIKeyActor</a>
- <a href="https://pkg.go.dev/github.com/anthropics/anthropic-sdk-go/v2">anthropic</a>.<a href="https://pkg.go.dev/github.com/anthropics/anthropic-sdk-go/v2#SpendLimitSeatTierScope">SpendLimitSeatTierScope</a>
- <a href="https://pkg.go.dev/github.com/anthropics/anthropic-sdk-go/v2">anthropic</a>.<a href="https://pkg.go.dev/github.com/anthropics/anthropic-sdk-go/v2#SpendLimitUsageTierScope">SpendLimitUsageTierScope</a>
- <a href="https://pkg.go.dev/github.com/anthropics/anthropic-sdk-go/v2">anthropic</a>.<a href="https://pkg.go.dev/github.com/anthropics/anthropic-sdk-go/v2#SpendLimitUserActor">SpendLimitUserActor</a>
- <a href="https://pkg.go.dev/github.com/anthropics/anthropic-sdk-go/v2">anthropic</a>.<a href="https://pkg.go.dev/github.com/anthropics/anthropic-sdk-go/v2#SpendLimitUserScope">SpendLimitUserScope</a>
- <a href="https://pkg.go.dev/github.com/anthropics/anthropic-sdk-go/v2">anthropic</a>.<a href="https://pkg.go.dev/github.com/anthropics/anthropic-sdk-go/v2#SpendLimitWorkspaceScope">SpendLimitWorkspaceScope</a>
- <a href="https://pkg.go.dev/github.com/anthropics/anthropic-sdk-go/v2">anthropic</a>.<a href="https://pkg.go.dev/github.com/anthropics/anthropic-sdk-go/v2#SpendSummary">SpendSummary</a>

### Effective

Methods:

- <code title="get /v1/organizations/spend_limits/effective">client.Organization.SpendLimits.Effective.<a href="https://pkg.go.dev/github.com/anthropics/anthropic-sdk-go/v2#OrganizationSpendLimitEffectiveService.List">List</a>(ctx <a href="https://pkg.go.dev/context">context</a>.<a href="https://pkg.go.dev/context#Context">Context</a>, query <a href="https://pkg.go.dev/github.com/anthropics/anthropic-sdk-go/v2">anthropic</a>.<a href="https://pkg.go.dev/github.com/anthropics/anthropic-sdk-go/v2#OrganizationSpendLimitEffectiveListParams">OrganizationSpendLimitEffectiveListParams</a>) (\*<a href="https://pkg.go.dev/github.com/anthropics/anthropic-sdk-go/v2/packages/pagination">pagination</a>.<a href="https://pkg.go.dev/github.com/anthropics/anthropic-sdk-go/v2/packages/pagination#PageCursor">PageCursor</a>[<a href="https://pkg.go.dev/github.com/anthropics/anthropic-sdk-go/v2">anthropic</a>.<a href="https://pkg.go.dev/github.com/anthropics/anthropic-sdk-go/v2#SpendSummary">SpendSummary</a>], <a href="https://pkg.go.dev/builtin#error">error</a>)</code>

### IncreaseRequests

Params Types:

- <a href="https://pkg.go.dev/github.com/anthropics/anthropic-sdk-go/v2">anthropic</a>.<a href="https://pkg.go.dev/github.com/anthropics/anthropic-sdk-go/v2#SpendLimitIncreaseRequestStatus">SpendLimitIncreaseRequestStatus</a>

Response Types:

- <a href="https://pkg.go.dev/github.com/anthropics/anthropic-sdk-go/v2">anthropic</a>.<a href="https://pkg.go.dev/github.com/anthropics/anthropic-sdk-go/v2#SpendLimitIncreaseRequest">SpendLimitIncreaseRequest</a>
- <a href="https://pkg.go.dev/github.com/anthropics/anthropic-sdk-go/v2">anthropic</a>.<a href="https://pkg.go.dev/github.com/anthropics/anthropic-sdk-go/v2#SpendLimitIncreaseRequestActorUnion">SpendLimitIncreaseRequestActorUnion</a>
- <a href="https://pkg.go.dev/github.com/anthropics/anthropic-sdk-go/v2">anthropic</a>.<a href="https://pkg.go.dev/github.com/anthropics/anthropic-sdk-go/v2#SpendLimitIncreaseRequestAutoApprovalResolution">SpendLimitIncreaseRequestAutoApprovalResolution</a>
- <a href="https://pkg.go.dev/github.com/anthropics/anthropic-sdk-go/v2">anthropic</a>.<a href="https://pkg.go.dev/github.com/anthropics/anthropic-sdk-go/v2#SpendLimitIncreaseRequestDecisionResolution">SpendLimitIncreaseRequestDecisionResolution</a>
- <a href="https://pkg.go.dev/github.com/anthropics/anthropic-sdk-go/v2">anthropic</a>.<a href="https://pkg.go.dev/github.com/anthropics/anthropic-sdk-go/v2#SpendLimitIncreaseRequestResolutionUnion">SpendLimitIncreaseRequestResolutionUnion</a>
- <a href="https://pkg.go.dev/github.com/anthropics/anthropic-sdk-go/v2">anthropic</a>.<a href="https://pkg.go.dev/github.com/anthropics/anthropic-sdk-go/v2#SpendLimitIncreaseRequestResolvedByUnion">SpendLimitIncreaseRequestResolvedByUnion</a>
- <a href="https://pkg.go.dev/github.com/anthropics/anthropic-sdk-go/v2">anthropic</a>.<a href="https://pkg.go.dev/github.com/anthropics/anthropic-sdk-go/v2#SpendLimitIncreaseRequestStatus">SpendLimitIncreaseRequestStatus</a>
- <a href="https://pkg.go.dev/github.com/anthropics/anthropic-sdk-go/v2">anthropic</a>.<a href="https://pkg.go.dev/github.com/anthropics/anthropic-sdk-go/v2#OrganizationSpendLimitIncreaseRequestApproveResponse">OrganizationSpendLimitIncreaseRequestApproveResponse</a>

Methods:

- <code title="get /v1/organizations/spend_limit_increase_requests/{spend_limit_increase_request_id}">client.Organization.SpendLimits.IncreaseRequests.<a href="https://pkg.go.dev/github.com/anthropics/anthropic-sdk-go/v2#OrganizationSpendLimitIncreaseRequestService.Get">Get</a>(ctx <a href="https://pkg.go.dev/context">context</a>.<a href="https://pkg.go.dev/context#Context">Context</a>, spendLimitIncreaseRequestID <a href="https://pkg.go.dev/builtin#string">string</a>) (\*<a href="https://pkg.go.dev/github.com/anthropics/anthropic-sdk-go/v2">anthropic</a>.<a href="https://pkg.go.dev/github.com/anthropics/anthropic-sdk-go/v2#SpendLimitIncreaseRequest">SpendLimitIncreaseRequest</a>, <a href="https://pkg.go.dev/builtin#error">error</a>)</code>
- <code title="get /v1/organizations/spend_limit_increase_requests">client.Organization.SpendLimits.IncreaseRequests.<a href="https://pkg.go.dev/github.com/anthropics/anthropic-sdk-go/v2#OrganizationSpendLimitIncreaseRequestService.List">List</a>(ctx <a href="https://pkg.go.dev/context">context</a>.<a href="https://pkg.go.dev/context#Context">Context</a>, query <a href="https://pkg.go.dev/github.com/anthropics/anthropic-sdk-go/v2">anthropic</a>.<a href="https://pkg.go.dev/github.com/anthropics/anthropic-sdk-go/v2#OrganizationSpendLimitIncreaseRequestListParams">OrganizationSpendLimitIncreaseRequestListParams</a>) (\*<a href="https://pkg.go.dev/github.com/anthropics/anthropic-sdk-go/v2/packages/pagination">pagination</a>.<a href="https://pkg.go.dev/github.com/anthropics/anthropic-sdk-go/v2/packages/pagination#PageCursor">PageCursor</a>[<a href="https://pkg.go.dev/github.com/anthropics/anthropic-sdk-go/v2">anthropic</a>.<a href="https://pkg.go.dev/github.com/anthropics/anthropic-sdk-go/v2#SpendLimitIncreaseRequest">SpendLimitIncreaseRequest</a>], <a href="https://pkg.go.dev/builtin#error">error</a>)</code>
- <code title="post /v1/organizations/spend_limit_increase_requests/{spend_limit_increase_request_id}/approve">client.Organization.SpendLimits.IncreaseRequests.<a href="https://pkg.go.dev/github.com/anthropics/anthropic-sdk-go/v2#OrganizationSpendLimitIncreaseRequestService.Approve">Approve</a>(ctx <a href="https://pkg.go.dev/context">context</a>.<a href="https://pkg.go.dev/context#Context">Context</a>, spendLimitIncreaseRequestID <a href="https://pkg.go.dev/builtin#string">string</a>, body <a href="https://pkg.go.dev/github.com/anthropics/anthropic-sdk-go/v2">anthropic</a>.<a href="https://pkg.go.dev/github.com/anthropics/anthropic-sdk-go/v2#OrganizationSpendLimitIncreaseRequestApproveParams">OrganizationSpendLimitIncreaseRequestApproveParams</a>) (\*<a href="https://pkg.go.dev/github.com/anthropics/anthropic-sdk-go/v2">anthropic</a>.<a href="https://pkg.go.dev/github.com/anthropics/anthropic-sdk-go/v2#OrganizationSpendLimitIncreaseRequestApproveResponse">OrganizationSpendLimitIncreaseRequestApproveResponse</a>, <a href="https://pkg.go.dev/builtin#error">error</a>)</code>
- <code title="post /v1/organizations/spend_limit_increase_requests/{spend_limit_increase_request_id}/deny">client.Organization.SpendLimits.IncreaseRequests.<a href="https://pkg.go.dev/github.com/anthropics/anthropic-sdk-go/v2#OrganizationSpendLimitIncreaseRequestService.Deny">Deny</a>(ctx <a href="https://pkg.go.dev/context">context</a>.<a href="https://pkg.go.dev/context#Context">Context</a>, spendLimitIncreaseRequestID <a href="https://pkg.go.dev/builtin#string">string</a>, body <a href="https://pkg.go.dev/github.com/anthropics/anthropic-sdk-go/v2">anthropic</a>.<a href="https://pkg.go.dev/github.com/anthropics/anthropic-sdk-go/v2#OrganizationSpendLimitIncreaseRequestDenyParams">OrganizationSpendLimitIncreaseRequestDenyParams</a>) (\*<a href="https://pkg.go.dev/github.com/anthropics/anthropic-sdk-go/v2">anthropic</a>.<a href="https://pkg.go.dev/github.com/anthropics/anthropic-sdk-go/v2#SpendLimitIncreaseRequest">SpendLimitIncreaseRequest</a>, <a href="https://pkg.go.dev/builtin#error">error</a>)</code>

## RBACGroups

Response Types:

- <a href="https://pkg.go.dev/github.com/anthropics/anthropic-sdk-go/v2">anthropic</a>.<a href="https://pkg.go.dev/github.com/anthropics/anthropic-sdk-go/v2#DeletedRBACGroup">DeletedRBACGroup</a>
- <a href="https://pkg.go.dev/github.com/anthropics/anthropic-sdk-go/v2">anthropic</a>.<a href="https://pkg.go.dev/github.com/anthropics/anthropic-sdk-go/v2#RBACGroup">RBACGroup</a>
- <a href="https://pkg.go.dev/github.com/anthropics/anthropic-sdk-go/v2">anthropic</a>.<a href="https://pkg.go.dev/github.com/anthropics/anthropic-sdk-go/v2#RBACGroupGrantsOwnerAccessErrorDetails">RBACGroupGrantsOwnerAccessErrorDetails</a>
- <a href="https://pkg.go.dev/github.com/anthropics/anthropic-sdk-go/v2">anthropic</a>.<a href="https://pkg.go.dev/github.com/anthropics/anthropic-sdk-go/v2#RBACGroupOwnerAccessUnconfirmedErrorDetails">RBACGroupOwnerAccessUnconfirmedErrorDetails</a>

Methods:

- <code title="post /v1/organizations/rbac_groups">client.Organization.RBACGroups.<a href="https://pkg.go.dev/github.com/anthropics/anthropic-sdk-go/v2#OrganizationRBACGroupService.New">New</a>(ctx <a href="https://pkg.go.dev/context">context</a>.<a href="https://pkg.go.dev/context#Context">Context</a>, body <a href="https://pkg.go.dev/github.com/anthropics/anthropic-sdk-go/v2">anthropic</a>.<a href="https://pkg.go.dev/github.com/anthropics/anthropic-sdk-go/v2#OrganizationRBACGroupNewParams">OrganizationRBACGroupNewParams</a>) (\*<a href="https://pkg.go.dev/github.com/anthropics/anthropic-sdk-go/v2">anthropic</a>.<a href="https://pkg.go.dev/github.com/anthropics/anthropic-sdk-go/v2#RBACGroup">RBACGroup</a>, <a href="https://pkg.go.dev/builtin#error">error</a>)</code>
- <code title="get /v1/organizations/rbac_groups/{rbac_group_id}">client.Organization.RBACGroups.<a href="https://pkg.go.dev/github.com/anthropics/anthropic-sdk-go/v2#OrganizationRBACGroupService.Get">Get</a>(ctx <a href="https://pkg.go.dev/context">context</a>.<a href="https://pkg.go.dev/context#Context">Context</a>, rbacGroupID <a href="https://pkg.go.dev/builtin#string">string</a>) (\*<a href="https://pkg.go.dev/github.com/anthropics/anthropic-sdk-go/v2">anthropic</a>.<a href="https://pkg.go.dev/github.com/anthropics/anthropic-sdk-go/v2#RBACGroup">RBACGroup</a>, <a href="https://pkg.go.dev/builtin#error">error</a>)</code>
- <code title="post /v1/organizations/rbac_groups/{rbac_group_id}">client.Organization.RBACGroups.<a href="https://pkg.go.dev/github.com/anthropics/anthropic-sdk-go/v2#OrganizationRBACGroupService.Update">Update</a>(ctx <a href="https://pkg.go.dev/context">context</a>.<a href="https://pkg.go.dev/context#Context">Context</a>, rbacGroupID <a href="https://pkg.go.dev/builtin#string">string</a>, body <a href="https://pkg.go.dev/github.com/anthropics/anthropic-sdk-go/v2">anthropic</a>.<a href="https://pkg.go.dev/github.com/anthropics/anthropic-sdk-go/v2#OrganizationRBACGroupUpdateParams">OrganizationRBACGroupUpdateParams</a>) (\*<a href="https://pkg.go.dev/github.com/anthropics/anthropic-sdk-go/v2">anthropic</a>.<a href="https://pkg.go.dev/github.com/anthropics/anthropic-sdk-go/v2#RBACGroup">RBACGroup</a>, <a href="https://pkg.go.dev/builtin#error">error</a>)</code>
- <code title="get /v1/organizations/rbac_groups">client.Organization.RBACGroups.<a href="https://pkg.go.dev/github.com/anthropics/anthropic-sdk-go/v2#OrganizationRBACGroupService.List">List</a>(ctx <a href="https://pkg.go.dev/context">context</a>.<a href="https://pkg.go.dev/context#Context">Context</a>, query <a href="https://pkg.go.dev/github.com/anthropics/anthropic-sdk-go/v2">anthropic</a>.<a href="https://pkg.go.dev/github.com/anthropics/anthropic-sdk-go/v2#OrganizationRBACGroupListParams">OrganizationRBACGroupListParams</a>) (\*<a href="https://pkg.go.dev/github.com/anthropics/anthropic-sdk-go/v2/packages/pagination">pagination</a>.<a href="https://pkg.go.dev/github.com/anthropics/anthropic-sdk-go/v2/packages/pagination#PageCursor">PageCursor</a>[<a href="https://pkg.go.dev/github.com/anthropics/anthropic-sdk-go/v2">anthropic</a>.<a href="https://pkg.go.dev/github.com/anthropics/anthropic-sdk-go/v2#RBACGroup">RBACGroup</a>], <a href="https://pkg.go.dev/builtin#error">error</a>)</code>
- <code title="delete /v1/organizations/rbac_groups/{rbac_group_id}">client.Organization.RBACGroups.<a href="https://pkg.go.dev/github.com/anthropics/anthropic-sdk-go/v2#OrganizationRBACGroupService.Delete">Delete</a>(ctx <a href="https://pkg.go.dev/context">context</a>.<a href="https://pkg.go.dev/context#Context">Context</a>, rbacGroupID <a href="https://pkg.go.dev/builtin#string">string</a>) (\*<a href="https://pkg.go.dev/github.com/anthropics/anthropic-sdk-go/v2">anthropic</a>.<a href="https://pkg.go.dev/github.com/anthropics/anthropic-sdk-go/v2#DeletedRBACGroup">DeletedRBACGroup</a>, <a href="https://pkg.go.dev/builtin#error">error</a>)</code>

### Members

Response Types:

- <a href="https://pkg.go.dev/github.com/anthropics/anthropic-sdk-go/v2">anthropic</a>.<a href="https://pkg.go.dev/github.com/anthropics/anthropic-sdk-go/v2#DeletedRBACGroupMember">DeletedRBACGroupMember</a>
- <a href="https://pkg.go.dev/github.com/anthropics/anthropic-sdk-go/v2">anthropic</a>.<a href="https://pkg.go.dev/github.com/anthropics/anthropic-sdk-go/v2#RBACGroupMember">RBACGroupMember</a>

Methods:

- <code title="get /v1/organizations/rbac_groups/{rbac_group_id}/members">client.Organization.RBACGroups.Members.<a href="https://pkg.go.dev/github.com/anthropics/anthropic-sdk-go/v2#OrganizationRBACGroupMemberService.List">List</a>(ctx <a href="https://pkg.go.dev/context">context</a>.<a href="https://pkg.go.dev/context#Context">Context</a>, rbacGroupID <a href="https://pkg.go.dev/builtin#string">string</a>, query <a href="https://pkg.go.dev/github.com/anthropics/anthropic-sdk-go/v2">anthropic</a>.<a href="https://pkg.go.dev/github.com/anthropics/anthropic-sdk-go/v2#OrganizationRBACGroupMemberListParams">OrganizationRBACGroupMemberListParams</a>) (\*<a href="https://pkg.go.dev/github.com/anthropics/anthropic-sdk-go/v2/packages/pagination">pagination</a>.<a href="https://pkg.go.dev/github.com/anthropics/anthropic-sdk-go/v2/packages/pagination#PageCursor">PageCursor</a>[<a href="https://pkg.go.dev/github.com/anthropics/anthropic-sdk-go/v2">anthropic</a>.<a href="https://pkg.go.dev/github.com/anthropics/anthropic-sdk-go/v2#RBACGroupMember">RBACGroupMember</a>], <a href="https://pkg.go.dev/builtin#error">error</a>)</code>
- <code title="post /v1/organizations/rbac_groups/{rbac_group_id}/members">client.Organization.RBACGroups.Members.<a href="https://pkg.go.dev/github.com/anthropics/anthropic-sdk-go/v2#OrganizationRBACGroupMemberService.Add">Add</a>(ctx <a href="https://pkg.go.dev/context">context</a>.<a href="https://pkg.go.dev/context#Context">Context</a>, rbacGroupID <a href="https://pkg.go.dev/builtin#string">string</a>, body <a href="https://pkg.go.dev/github.com/anthropics/anthropic-sdk-go/v2">anthropic</a>.<a href="https://pkg.go.dev/github.com/anthropics/anthropic-sdk-go/v2#OrganizationRBACGroupMemberAddParams">OrganizationRBACGroupMemberAddParams</a>) (\*<a href="https://pkg.go.dev/github.com/anthropics/anthropic-sdk-go/v2">anthropic</a>.<a href="https://pkg.go.dev/github.com/anthropics/anthropic-sdk-go/v2#RBACGroupMember">RBACGroupMember</a>, <a href="https://pkg.go.dev/builtin#error">error</a>)</code>
- <code title="delete /v1/organizations/rbac_groups/{rbac_group_id}/members/{user_id}">client.Organization.RBACGroups.Members.<a href="https://pkg.go.dev/github.com/anthropics/anthropic-sdk-go/v2#OrganizationRBACGroupMemberService.Remove">Remove</a>(ctx <a href="https://pkg.go.dev/context">context</a>.<a href="https://pkg.go.dev/context#Context">Context</a>, userID <a href="https://pkg.go.dev/builtin#string">string</a>, body <a href="https://pkg.go.dev/github.com/anthropics/anthropic-sdk-go/v2">anthropic</a>.<a href="https://pkg.go.dev/github.com/anthropics/anthropic-sdk-go/v2#OrganizationRBACGroupMemberRemoveParams">OrganizationRBACGroupMemberRemoveParams</a>) (\*<a href="https://pkg.go.dev/github.com/anthropics/anthropic-sdk-go/v2">anthropic</a>.<a href="https://pkg.go.dev/github.com/anthropics/anthropic-sdk-go/v2#DeletedRBACGroupMember">DeletedRBACGroupMember</a>, <a href="https://pkg.go.dev/builtin#error">error</a>)</code>

## RBACRoles

Response Types:

- <a href="https://pkg.go.dev/github.com/anthropics/anthropic-sdk-go/v2">anthropic</a>.<a href="https://pkg.go.dev/github.com/anthropics/anthropic-sdk-go/v2#RBACRole">RBACRole</a>
- <a href="https://pkg.go.dev/github.com/anthropics/anthropic-sdk-go/v2">anthropic</a>.<a href="https://pkg.go.dev/github.com/anthropics/anthropic-sdk-go/v2#RBACRoleSourceUnion">RBACRoleSourceUnion</a>
- <a href="https://pkg.go.dev/github.com/anthropics/anthropic-sdk-go/v2">anthropic</a>.<a href="https://pkg.go.dev/github.com/anthropics/anthropic-sdk-go/v2#RBACRoleSourceBuiltIn">RBACRoleSourceBuiltIn</a>
- <a href="https://pkg.go.dev/github.com/anthropics/anthropic-sdk-go/v2">anthropic</a>.<a href="https://pkg.go.dev/github.com/anthropics/anthropic-sdk-go/v2#RBACRoleSourceCustom">RBACRoleSourceCustom</a>

Methods:

- <code title="get /v1/organizations/rbac_roles/{rbac_role_id}">client.Organization.RBACRoles.<a href="https://pkg.go.dev/github.com/anthropics/anthropic-sdk-go/v2#OrganizationRBACRoleService.Get">Get</a>(ctx <a href="https://pkg.go.dev/context">context</a>.<a href="https://pkg.go.dev/context#Context">Context</a>, rbacRoleID <a href="https://pkg.go.dev/builtin#string">string</a>) (\*<a href="https://pkg.go.dev/github.com/anthropics/anthropic-sdk-go/v2">anthropic</a>.<a href="https://pkg.go.dev/github.com/anthropics/anthropic-sdk-go/v2#RBACRole">RBACRole</a>, <a href="https://pkg.go.dev/builtin#error">error</a>)</code>
- <code title="get /v1/organizations/rbac_roles">client.Organization.RBACRoles.<a href="https://pkg.go.dev/github.com/anthropics/anthropic-sdk-go/v2#OrganizationRBACRoleService.List">List</a>(ctx <a href="https://pkg.go.dev/context">context</a>.<a href="https://pkg.go.dev/context#Context">Context</a>, query <a href="https://pkg.go.dev/github.com/anthropics/anthropic-sdk-go/v2">anthropic</a>.<a href="https://pkg.go.dev/github.com/anthropics/anthropic-sdk-go/v2#OrganizationRBACRoleListParams">OrganizationRBACRoleListParams</a>) (\*<a href="https://pkg.go.dev/github.com/anthropics/anthropic-sdk-go/v2/packages/pagination">pagination</a>.<a href="https://pkg.go.dev/github.com/anthropics/anthropic-sdk-go/v2/packages/pagination#PageCursor">PageCursor</a>[<a href="https://pkg.go.dev/github.com/anthropics/anthropic-sdk-go/v2">anthropic</a>.<a href="https://pkg.go.dev/github.com/anthropics/anthropic-sdk-go/v2#RBACRole">RBACRole</a>], <a href="https://pkg.go.dev/builtin#error">error</a>)</code>

### Permissions

Response Types:

- <a href="https://pkg.go.dev/github.com/anthropics/anthropic-sdk-go/v2">anthropic</a>.<a href="https://pkg.go.dev/github.com/anthropics/anthropic-sdk-go/v2#RBACAllConnectorsPermissionResource">RBACAllConnectorsPermissionResource</a>
- <a href="https://pkg.go.dev/github.com/anthropics/anthropic-sdk-go/v2">anthropic</a>.<a href="https://pkg.go.dev/github.com/anthropics/anthropic-sdk-go/v2#RBACConnectorPermissionResource">RBACConnectorPermissionResource</a>
- <a href="https://pkg.go.dev/github.com/anthropics/anthropic-sdk-go/v2">anthropic</a>.<a href="https://pkg.go.dev/github.com/anthropics/anthropic-sdk-go/v2#RBACConnectorScopePermissionResource">RBACConnectorScopePermissionResource</a>
- <a href="https://pkg.go.dev/github.com/anthropics/anthropic-sdk-go/v2">anthropic</a>.<a href="https://pkg.go.dev/github.com/anthropics/anthropic-sdk-go/v2#RBACConnectorToolPermissionResource">RBACConnectorToolPermissionResource</a>
- <a href="https://pkg.go.dev/github.com/anthropics/anthropic-sdk-go/v2">anthropic</a>.<a href="https://pkg.go.dev/github.com/anthropics/anthropic-sdk-go/v2#RBACOrganizationPermissionResource">RBACOrganizationPermissionResource</a>
- <a href="https://pkg.go.dev/github.com/anthropics/anthropic-sdk-go/v2">anthropic</a>.<a href="https://pkg.go.dev/github.com/anthropics/anthropic-sdk-go/v2#RBACRolePermission">RBACRolePermission</a>

Methods:

- <code title="get /v1/organizations/rbac_roles/{rbac_role_id}/permissions">client.Organization.RBACRoles.Permissions.<a href="https://pkg.go.dev/github.com/anthropics/anthropic-sdk-go/v2#OrganizationRBACRolePermissionService.List">List</a>(ctx <a href="https://pkg.go.dev/context">context</a>.<a href="https://pkg.go.dev/context#Context">Context</a>, rbacRoleID <a href="https://pkg.go.dev/builtin#string">string</a>, query <a href="https://pkg.go.dev/github.com/anthropics/anthropic-sdk-go/v2">anthropic</a>.<a href="https://pkg.go.dev/github.com/anthropics/anthropic-sdk-go/v2#OrganizationRBACRolePermissionListParams">OrganizationRBACRolePermissionListParams</a>) (\*<a href="https://pkg.go.dev/github.com/anthropics/anthropic-sdk-go/v2/packages/pagination">pagination</a>.<a href="https://pkg.go.dev/github.com/anthropics/anthropic-sdk-go/v2/packages/pagination#PageCursor">PageCursor</a>[<a href="https://pkg.go.dev/github.com/anthropics/anthropic-sdk-go/v2">anthropic</a>.<a href="https://pkg.go.dev/github.com/anthropics/anthropic-sdk-go/v2#RBACRolePermission">RBACRolePermission</a>], <a href="https://pkg.go.dev/builtin#error">error</a>)</code>

## Plugins

Params Types:

- <a href="https://pkg.go.dev/github.com/anthropics/anthropic-sdk-go/v2">anthropic</a>.<a href="https://pkg.go.dev/github.com/anthropics/anthropic-sdk-go/v2#PluginInstallationPreference">PluginInstallationPreference</a>
- <a href="https://pkg.go.dev/github.com/anthropics/anthropic-sdk-go/v2">anthropic</a>.<a href="https://pkg.go.dev/github.com/anthropics/anthropic-sdk-go/v2#PluginOwnerType">PluginOwnerType</a>

Response Types:

- <a href="https://pkg.go.dev/github.com/anthropics/anthropic-sdk-go/v2">anthropic</a>.<a href="https://pkg.go.dev/github.com/anthropics/anthropic-sdk-go/v2#DeletedPlugin">DeletedPlugin</a>
- <a href="https://pkg.go.dev/github.com/anthropics/anthropic-sdk-go/v2">anthropic</a>.<a href="https://pkg.go.dev/github.com/anthropics/anthropic-sdk-go/v2#Plugin">Plugin</a>
- <a href="https://pkg.go.dev/github.com/anthropics/anthropic-sdk-go/v2">anthropic</a>.<a href="https://pkg.go.dev/github.com/anthropics/anthropic-sdk-go/v2#PluginActorUnion">PluginActorUnion</a>
- <a href="https://pkg.go.dev/github.com/anthropics/anthropic-sdk-go/v2">anthropic</a>.<a href="https://pkg.go.dev/github.com/anthropics/anthropic-sdk-go/v2#PluginAPIActor">PluginAPIActor</a>
- <a href="https://pkg.go.dev/github.com/anthropics/anthropic-sdk-go/v2">anthropic</a>.<a href="https://pkg.go.dev/github.com/anthropics/anthropic-sdk-go/v2#PluginComponent">PluginComponent</a>
- <a href="https://pkg.go.dev/github.com/anthropics/anthropic-sdk-go/v2">anthropic</a>.<a href="https://pkg.go.dev/github.com/anthropics/anthropic-sdk-go/v2#PluginContentScan">PluginContentScan</a>
- <a href="https://pkg.go.dev/github.com/anthropics/anthropic-sdk-go/v2">anthropic</a>.<a href="https://pkg.go.dev/github.com/anthropics/anthropic-sdk-go/v2#PluginInstallationPreference">PluginInstallationPreference</a>
- <a href="https://pkg.go.dev/github.com/anthropics/anthropic-sdk-go/v2">anthropic</a>.<a href="https://pkg.go.dev/github.com/anthropics/anthropic-sdk-go/v2#PluginInstallationTargetUnion">PluginInstallationTargetUnion</a>
- <a href="https://pkg.go.dev/github.com/anthropics/anthropic-sdk-go/v2">anthropic</a>.<a href="https://pkg.go.dev/github.com/anthropics/anthropic-sdk-go/v2#PluginNameTakenErrorDetails">PluginNameTakenErrorDetails</a>
- <a href="https://pkg.go.dev/github.com/anthropics/anthropic-sdk-go/v2">anthropic</a>.<a href="https://pkg.go.dev/github.com/anthropics/anthropic-sdk-go/v2#PluginOwnerUnion">PluginOwnerUnion</a>
- <a href="https://pkg.go.dev/github.com/anthropics/anthropic-sdk-go/v2">anthropic</a>.<a href="https://pkg.go.dev/github.com/anthropics/anthropic-sdk-go/v2#PluginOwnerOrganization">PluginOwnerOrganization</a>
- <a href="https://pkg.go.dev/github.com/anthropics/anthropic-sdk-go/v2">anthropic</a>.<a href="https://pkg.go.dev/github.com/anthropics/anthropic-sdk-go/v2#PluginOwnerUser">PluginOwnerUser</a>
- <a href="https://pkg.go.dev/github.com/anthropics/anthropic-sdk-go/v2">anthropic</a>.<a href="https://pkg.go.dev/github.com/anthropics/anthropic-sdk-go/v2#PluginReach">PluginReach</a>
- <a href="https://pkg.go.dev/github.com/anthropics/anthropic-sdk-go/v2">anthropic</a>.<a href="https://pkg.go.dev/github.com/anthropics/anthropic-sdk-go/v2#PluginShareTargetUnion">PluginShareTargetUnion</a>
- <a href="https://pkg.go.dev/github.com/anthropics/anthropic-sdk-go/v2">anthropic</a>.<a href="https://pkg.go.dev/github.com/anthropics/anthropic-sdk-go/v2#PluginTargetOrganization">PluginTargetOrganization</a>
- <a href="https://pkg.go.dev/github.com/anthropics/anthropic-sdk-go/v2">anthropic</a>.<a href="https://pkg.go.dev/github.com/anthropics/anthropic-sdk-go/v2#PluginTargetOrganizationMember">PluginTargetOrganizationMember</a>
- <a href="https://pkg.go.dev/github.com/anthropics/anthropic-sdk-go/v2">anthropic</a>.<a href="https://pkg.go.dev/github.com/anthropics/anthropic-sdk-go/v2#PluginTargetRBACGroup">PluginTargetRBACGroup</a>
- <a href="https://pkg.go.dev/github.com/anthropics/anthropic-sdk-go/v2">anthropic</a>.<a href="https://pkg.go.dev/github.com/anthropics/anthropic-sdk-go/v2#PluginUserActor">PluginUserActor</a>
- <a href="https://pkg.go.dev/github.com/anthropics/anthropic-sdk-go/v2">anthropic</a>.<a href="https://pkg.go.dev/github.com/anthropics/anthropic-sdk-go/v2#RegistrationPendingErrorDetails">RegistrationPendingErrorDetails</a>
- <a href="https://pkg.go.dev/github.com/anthropics/anthropic-sdk-go/v2">anthropic</a>.<a href="https://pkg.go.dev/github.com/anthropics/anthropic-sdk-go/v2#ScanFailedErrorDetails">ScanFailedErrorDetails</a>
- <a href="https://pkg.go.dev/github.com/anthropics/anthropic-sdk-go/v2">anthropic</a>.<a href="https://pkg.go.dev/github.com/anthropics/anthropic-sdk-go/v2#ScanPendingErrorDetails">ScanPendingErrorDetails</a>

Methods:

- <code title="post /v1/organizations/plugins">client.Organization.Plugins.<a href="https://pkg.go.dev/github.com/anthropics/anthropic-sdk-go/v2#OrganizationPluginService.New">New</a>(ctx <a href="https://pkg.go.dev/context">context</a>.<a href="https://pkg.go.dev/context#Context">Context</a>, body <a href="https://pkg.go.dev/github.com/anthropics/anthropic-sdk-go/v2">anthropic</a>.<a href="https://pkg.go.dev/github.com/anthropics/anthropic-sdk-go/v2#OrganizationPluginNewParams">OrganizationPluginNewParams</a>) (\*<a href="https://pkg.go.dev/github.com/anthropics/anthropic-sdk-go/v2">anthropic</a>.<a href="https://pkg.go.dev/github.com/anthropics/anthropic-sdk-go/v2#Plugin">Plugin</a>, <a href="https://pkg.go.dev/builtin#error">error</a>)</code>
- <code title="get /v1/organizations/plugins/{plugin_id}">client.Organization.Plugins.<a href="https://pkg.go.dev/github.com/anthropics/anthropic-sdk-go/v2#OrganizationPluginService.Get">Get</a>(ctx <a href="https://pkg.go.dev/context">context</a>.<a href="https://pkg.go.dev/context#Context">Context</a>, pluginID <a href="https://pkg.go.dev/builtin#string">string</a>, query <a href="https://pkg.go.dev/github.com/anthropics/anthropic-sdk-go/v2">anthropic</a>.<a href="https://pkg.go.dev/github.com/anthropics/anthropic-sdk-go/v2#OrganizationPluginGetParams">OrganizationPluginGetParams</a>) (\*<a href="https://pkg.go.dev/github.com/anthropics/anthropic-sdk-go/v2">anthropic</a>.<a href="https://pkg.go.dev/github.com/anthropics/anthropic-sdk-go/v2#Plugin">Plugin</a>, <a href="https://pkg.go.dev/builtin#error">error</a>)</code>
- <code title="post /v1/organizations/plugins/{plugin_id}">client.Organization.Plugins.<a href="https://pkg.go.dev/github.com/anthropics/anthropic-sdk-go/v2#OrganizationPluginService.Update">Update</a>(ctx <a href="https://pkg.go.dev/context">context</a>.<a href="https://pkg.go.dev/context#Context">Context</a>, pluginID <a href="https://pkg.go.dev/builtin#string">string</a>, body <a href="https://pkg.go.dev/github.com/anthropics/anthropic-sdk-go/v2">anthropic</a>.<a href="https://pkg.go.dev/github.com/anthropics/anthropic-sdk-go/v2#OrganizationPluginUpdateParams">OrganizationPluginUpdateParams</a>) (\*<a href="https://pkg.go.dev/github.com/anthropics/anthropic-sdk-go/v2">anthropic</a>.<a href="https://pkg.go.dev/github.com/anthropics/anthropic-sdk-go/v2#Plugin">Plugin</a>, <a href="https://pkg.go.dev/builtin#error">error</a>)</code>
- <code title="get /v1/organizations/plugins">client.Organization.Plugins.<a href="https://pkg.go.dev/github.com/anthropics/anthropic-sdk-go/v2#OrganizationPluginService.List">List</a>(ctx <a href="https://pkg.go.dev/context">context</a>.<a href="https://pkg.go.dev/context#Context">Context</a>, query <a href="https://pkg.go.dev/github.com/anthropics/anthropic-sdk-go/v2">anthropic</a>.<a href="https://pkg.go.dev/github.com/anthropics/anthropic-sdk-go/v2#OrganizationPluginListParams">OrganizationPluginListParams</a>) (\*<a href="https://pkg.go.dev/github.com/anthropics/anthropic-sdk-go/v2/packages/pagination">pagination</a>.<a href="https://pkg.go.dev/github.com/anthropics/anthropic-sdk-go/v2/packages/pagination#PageCursor">PageCursor</a>[<a href="https://pkg.go.dev/github.com/anthropics/anthropic-sdk-go/v2">anthropic</a>.<a href="https://pkg.go.dev/github.com/anthropics/anthropic-sdk-go/v2#Plugin">Plugin</a>], <a href="https://pkg.go.dev/builtin#error">error</a>)</code>
- <code title="delete /v1/organizations/plugins/{plugin_id}">client.Organization.Plugins.<a href="https://pkg.go.dev/github.com/anthropics/anthropic-sdk-go/v2#OrganizationPluginService.Delete">Delete</a>(ctx <a href="https://pkg.go.dev/context">context</a>.<a href="https://pkg.go.dev/context#Context">Context</a>, pluginID <a href="https://pkg.go.dev/builtin#string">string</a>) (\*<a href="https://pkg.go.dev/github.com/anthropics/anthropic-sdk-go/v2">anthropic</a>.<a href="https://pkg.go.dev/github.com/anthropics/anthropic-sdk-go/v2#DeletedPlugin">DeletedPlugin</a>, <a href="https://pkg.go.dev/builtin#error">error</a>)</code>

### Versions

Response Types:

- <a href="https://pkg.go.dev/github.com/anthropics/anthropic-sdk-go/v2">anthropic</a>.<a href="https://pkg.go.dev/github.com/anthropics/anthropic-sdk-go/v2#PluginVersion">PluginVersion</a>

Methods:

- <code title="post /v1/organizations/plugins/{plugin_id}/versions">client.Organization.Plugins.Versions.<a href="https://pkg.go.dev/github.com/anthropics/anthropic-sdk-go/v2#OrganizationPluginVersionService.New">New</a>(ctx <a href="https://pkg.go.dev/context">context</a>.<a href="https://pkg.go.dev/context#Context">Context</a>, pluginID <a href="https://pkg.go.dev/builtin#string">string</a>, body <a href="https://pkg.go.dev/github.com/anthropics/anthropic-sdk-go/v2">anthropic</a>.<a href="https://pkg.go.dev/github.com/anthropics/anthropic-sdk-go/v2#OrganizationPluginVersionNewParams">OrganizationPluginVersionNewParams</a>) (\*<a href="https://pkg.go.dev/github.com/anthropics/anthropic-sdk-go/v2">anthropic</a>.<a href="https://pkg.go.dev/github.com/anthropics/anthropic-sdk-go/v2#PluginVersion">PluginVersion</a>, <a href="https://pkg.go.dev/builtin#error">error</a>)</code>
- <code title="get /v1/organizations/plugins/{plugin_id}/versions/{version}">client.Organization.Plugins.Versions.<a href="https://pkg.go.dev/github.com/anthropics/anthropic-sdk-go/v2#OrganizationPluginVersionService.Get">Get</a>(ctx <a href="https://pkg.go.dev/context">context</a>.<a href="https://pkg.go.dev/context#Context">Context</a>, version <a href="https://pkg.go.dev/builtin#string">string</a>, params <a href="https://pkg.go.dev/github.com/anthropics/anthropic-sdk-go/v2">anthropic</a>.<a href="https://pkg.go.dev/github.com/anthropics/anthropic-sdk-go/v2#OrganizationPluginVersionGetParams">OrganizationPluginVersionGetParams</a>) (\*<a href="https://pkg.go.dev/github.com/anthropics/anthropic-sdk-go/v2">anthropic</a>.<a href="https://pkg.go.dev/github.com/anthropics/anthropic-sdk-go/v2#PluginVersion">PluginVersion</a>, <a href="https://pkg.go.dev/builtin#error">error</a>)</code>
- <code title="get /v1/organizations/plugins/{plugin_id}/versions">client.Organization.Plugins.Versions.<a href="https://pkg.go.dev/github.com/anthropics/anthropic-sdk-go/v2#OrganizationPluginVersionService.List">List</a>(ctx <a href="https://pkg.go.dev/context">context</a>.<a href="https://pkg.go.dev/context#Context">Context</a>, pluginID <a href="https://pkg.go.dev/builtin#string">string</a>, query <a href="https://pkg.go.dev/github.com/anthropics/anthropic-sdk-go/v2">anthropic</a>.<a href="https://pkg.go.dev/github.com/anthropics/anthropic-sdk-go/v2#OrganizationPluginVersionListParams">OrganizationPluginVersionListParams</a>) (\*<a href="https://pkg.go.dev/github.com/anthropics/anthropic-sdk-go/v2/packages/pagination">pagination</a>.<a href="https://pkg.go.dev/github.com/anthropics/anthropic-sdk-go/v2/packages/pagination#PageCursor">PageCursor</a>[<a href="https://pkg.go.dev/github.com/anthropics/anthropic-sdk-go/v2">anthropic</a>.<a href="https://pkg.go.dev/github.com/anthropics/anthropic-sdk-go/v2#PluginVersion">PluginVersion</a>], <a href="https://pkg.go.dev/builtin#error">error</a>)</code>
- <code title="get /v1/organizations/plugins/{plugin_id}/versions/{version}/content">client.Organization.Plugins.Versions.<a href="https://pkg.go.dev/github.com/anthropics/anthropic-sdk-go/v2#OrganizationPluginVersionService.Download">Download</a>(ctx <a href="https://pkg.go.dev/context">context</a>.<a href="https://pkg.go.dev/context#Context">Context</a>, version <a href="https://pkg.go.dev/builtin#string">string</a>, params <a href="https://pkg.go.dev/github.com/anthropics/anthropic-sdk-go/v2">anthropic</a>.<a href="https://pkg.go.dev/github.com/anthropics/anthropic-sdk-go/v2#OrganizationPluginVersionDownloadParams">OrganizationPluginVersionDownloadParams</a>) (\*http.Response, <a href="https://pkg.go.dev/builtin#error">error</a>)</code>

### InstallationSettings

Response Types:

- <a href="https://pkg.go.dev/github.com/anthropics/anthropic-sdk-go/v2">anthropic</a>.<a href="https://pkg.go.dev/github.com/anthropics/anthropic-sdk-go/v2#DeletedPluginInstallationSetting">DeletedPluginInstallationSetting</a>
- <a href="https://pkg.go.dev/github.com/anthropics/anthropic-sdk-go/v2">anthropic</a>.<a href="https://pkg.go.dev/github.com/anthropics/anthropic-sdk-go/v2#PluginInstallationSetting">PluginInstallationSetting</a>

Methods:

- <code title="post /v1/organizations/plugins/{plugin_id}/installation_settings/{target}">client.Organization.Plugins.InstallationSettings.<a href="https://pkg.go.dev/github.com/anthropics/anthropic-sdk-go/v2#OrganizationPluginInstallationSettingService.Update">Update</a>(ctx <a href="https://pkg.go.dev/context">context</a>.<a href="https://pkg.go.dev/context#Context">Context</a>, target <a href="https://pkg.go.dev/builtin#string">string</a>, params <a href="https://pkg.go.dev/github.com/anthropics/anthropic-sdk-go/v2">anthropic</a>.<a href="https://pkg.go.dev/github.com/anthropics/anthropic-sdk-go/v2#OrganizationPluginInstallationSettingUpdateParams">OrganizationPluginInstallationSettingUpdateParams</a>) (\*<a href="https://pkg.go.dev/github.com/anthropics/anthropic-sdk-go/v2">anthropic</a>.<a href="https://pkg.go.dev/github.com/anthropics/anthropic-sdk-go/v2#PluginInstallationSetting">PluginInstallationSetting</a>, <a href="https://pkg.go.dev/builtin#error">error</a>)</code>
- <code title="get /v1/organizations/plugins/{plugin_id}/installation_settings">client.Organization.Plugins.InstallationSettings.<a href="https://pkg.go.dev/github.com/anthropics/anthropic-sdk-go/v2#OrganizationPluginInstallationSettingService.List">List</a>(ctx <a href="https://pkg.go.dev/context">context</a>.<a href="https://pkg.go.dev/context#Context">Context</a>, pluginID <a href="https://pkg.go.dev/builtin#string">string</a>, query <a href="https://pkg.go.dev/github.com/anthropics/anthropic-sdk-go/v2">anthropic</a>.<a href="https://pkg.go.dev/github.com/anthropics/anthropic-sdk-go/v2#OrganizationPluginInstallationSettingListParams">OrganizationPluginInstallationSettingListParams</a>) (\*<a href="https://pkg.go.dev/github.com/anthropics/anthropic-sdk-go/v2/packages/pagination">pagination</a>.<a href="https://pkg.go.dev/github.com/anthropics/anthropic-sdk-go/v2/packages/pagination#PageCursor">PageCursor</a>[<a href="https://pkg.go.dev/github.com/anthropics/anthropic-sdk-go/v2">anthropic</a>.<a href="https://pkg.go.dev/github.com/anthropics/anthropic-sdk-go/v2#PluginInstallationSetting">PluginInstallationSetting</a>], <a href="https://pkg.go.dev/builtin#error">error</a>)</code>
- <code title="delete /v1/organizations/plugins/{plugin_id}/installation_settings/{target}">client.Organization.Plugins.InstallationSettings.<a href="https://pkg.go.dev/github.com/anthropics/anthropic-sdk-go/v2#OrganizationPluginInstallationSettingService.Remove">Remove</a>(ctx <a href="https://pkg.go.dev/context">context</a>.<a href="https://pkg.go.dev/context#Context">Context</a>, target <a href="https://pkg.go.dev/builtin#string">string</a>, body <a href="https://pkg.go.dev/github.com/anthropics/anthropic-sdk-go/v2">anthropic</a>.<a href="https://pkg.go.dev/github.com/anthropics/anthropic-sdk-go/v2#OrganizationPluginInstallationSettingRemoveParams">OrganizationPluginInstallationSettingRemoveParams</a>) (\*<a href="https://pkg.go.dev/github.com/anthropics/anthropic-sdk-go/v2">anthropic</a>.<a href="https://pkg.go.dev/github.com/anthropics/anthropic-sdk-go/v2#DeletedPluginInstallationSetting">DeletedPluginInstallationSetting</a>, <a href="https://pkg.go.dev/builtin#error">error</a>)</code>

### Shares

Response Types:

- <a href="https://pkg.go.dev/github.com/anthropics/anthropic-sdk-go/v2">anthropic</a>.<a href="https://pkg.go.dev/github.com/anthropics/anthropic-sdk-go/v2#PluginShare">PluginShare</a>

Methods:

- <code title="get /v1/organizations/plugins/{plugin_id}/shares">client.Organization.Plugins.Shares.<a href="https://pkg.go.dev/github.com/anthropics/anthropic-sdk-go/v2#OrganizationPluginShareService.List">List</a>(ctx <a href="https://pkg.go.dev/context">context</a>.<a href="https://pkg.go.dev/context#Context">Context</a>, pluginID <a href="https://pkg.go.dev/builtin#string">string</a>, query <a href="https://pkg.go.dev/github.com/anthropics/anthropic-sdk-go/v2">anthropic</a>.<a href="https://pkg.go.dev/github.com/anthropics/anthropic-sdk-go/v2#OrganizationPluginShareListParams">OrganizationPluginShareListParams</a>) (\*<a href="https://pkg.go.dev/github.com/anthropics/anthropic-sdk-go/v2/packages/pagination">pagination</a>.<a href="https://pkg.go.dev/github.com/anthropics/anthropic-sdk-go/v2/packages/pagination#PageCursor">PageCursor</a>[<a href="https://pkg.go.dev/github.com/anthropics/anthropic-sdk-go/v2">anthropic</a>.<a href="https://pkg.go.dev/github.com/anthropics/anthropic-sdk-go/v2#PluginShare">PluginShare</a>], <a href="https://pkg.go.dev/builtin#error">error</a>)</code>

## PluginMarketplaces

Params Types:

- <a href="https://pkg.go.dev/github.com/anthropics/anthropic-sdk-go/v2">anthropic</a>.<a href="https://pkg.go.dev/github.com/anthropics/anthropic-sdk-go/v2#PluginMarketplaceSource">PluginMarketplaceSource</a>

Response Types:

- <a href="https://pkg.go.dev/github.com/anthropics/anthropic-sdk-go/v2">anthropic</a>.<a href="https://pkg.go.dev/github.com/anthropics/anthropic-sdk-go/v2#PluginMarketplace">PluginMarketplace</a>
- <a href="https://pkg.go.dev/github.com/anthropics/anthropic-sdk-go/v2">anthropic</a>.<a href="https://pkg.go.dev/github.com/anthropics/anthropic-sdk-go/v2#PluginMarketplaceSource">PluginMarketplaceSource</a>
- <a href="https://pkg.go.dev/github.com/anthropics/anthropic-sdk-go/v2">anthropic</a>.<a href="https://pkg.go.dev/github.com/anthropics/anthropic-sdk-go/v2#PluginMarketplaceValidationPluginErrorObject">PluginMarketplaceValidationPluginErrorObject</a>
- <a href="https://pkg.go.dev/github.com/anthropics/anthropic-sdk-go/v2">anthropic</a>.<a href="https://pkg.go.dev/github.com/anthropics/anthropic-sdk-go/v2#PluginMarketplaceValidationPluginWarning">PluginMarketplaceValidationPluginWarning</a>
- <a href="https://pkg.go.dev/github.com/anthropics/anthropic-sdk-go/v2">anthropic</a>.<a href="https://pkg.go.dev/github.com/anthropics/anthropic-sdk-go/v2#PluginMarketplaceValidationPluginWarnings">PluginMarketplaceValidationPluginWarnings</a>
- <a href="https://pkg.go.dev/github.com/anthropics/anthropic-sdk-go/v2">anthropic</a>.<a href="https://pkg.go.dev/github.com/anthropics/anthropic-sdk-go/v2#PluginMarketplaceValidationReport">PluginMarketplaceValidationReport</a>

Methods:

- <code title="get /v1/organizations/plugin_marketplaces/{marketplace_id}">client.Organization.PluginMarketplaces.<a href="https://pkg.go.dev/github.com/anthropics/anthropic-sdk-go/v2#OrganizationPluginMarketplaceService.Get">Get</a>(ctx <a href="https://pkg.go.dev/context">context</a>.<a href="https://pkg.go.dev/context#Context">Context</a>, marketplaceID <a href="https://pkg.go.dev/builtin#string">string</a>, query <a href="https://pkg.go.dev/github.com/anthropics/anthropic-sdk-go/v2">anthropic</a>.<a href="https://pkg.go.dev/github.com/anthropics/anthropic-sdk-go/v2#OrganizationPluginMarketplaceGetParams">OrganizationPluginMarketplaceGetParams</a>) (\*<a href="https://pkg.go.dev/github.com/anthropics/anthropic-sdk-go/v2">anthropic</a>.<a href="https://pkg.go.dev/github.com/anthropics/anthropic-sdk-go/v2#PluginMarketplace">PluginMarketplace</a>, <a href="https://pkg.go.dev/builtin#error">error</a>)</code>
- <code title="post /v1/organizations/plugin_marketplaces/{marketplace_id}">client.Organization.PluginMarketplaces.<a href="https://pkg.go.dev/github.com/anthropics/anthropic-sdk-go/v2#OrganizationPluginMarketplaceService.Update">Update</a>(ctx <a href="https://pkg.go.dev/context">context</a>.<a href="https://pkg.go.dev/context#Context">Context</a>, marketplaceID <a href="https://pkg.go.dev/builtin#string">string</a>, body <a href="https://pkg.go.dev/github.com/anthropics/anthropic-sdk-go/v2">anthropic</a>.<a href="https://pkg.go.dev/github.com/anthropics/anthropic-sdk-go/v2#OrganizationPluginMarketplaceUpdateParams">OrganizationPluginMarketplaceUpdateParams</a>) (\*<a href="https://pkg.go.dev/github.com/anthropics/anthropic-sdk-go/v2">anthropic</a>.<a href="https://pkg.go.dev/github.com/anthropics/anthropic-sdk-go/v2#PluginMarketplace">PluginMarketplace</a>, <a href="https://pkg.go.dev/builtin#error">error</a>)</code>
- <code title="get /v1/organizations/plugin_marketplaces">client.Organization.PluginMarketplaces.<a href="https://pkg.go.dev/github.com/anthropics/anthropic-sdk-go/v2#OrganizationPluginMarketplaceService.List">List</a>(ctx <a href="https://pkg.go.dev/context">context</a>.<a href="https://pkg.go.dev/context#Context">Context</a>, query <a href="https://pkg.go.dev/github.com/anthropics/anthropic-sdk-go/v2">anthropic</a>.<a href="https://pkg.go.dev/github.com/anthropics/anthropic-sdk-go/v2#OrganizationPluginMarketplaceListParams">OrganizationPluginMarketplaceListParams</a>) (\*<a href="https://pkg.go.dev/github.com/anthropics/anthropic-sdk-go/v2/packages/pagination">pagination</a>.<a href="https://pkg.go.dev/github.com/anthropics/anthropic-sdk-go/v2/packages/pagination#PageCursor">PageCursor</a>[<a href="https://pkg.go.dev/github.com/anthropics/anthropic-sdk-go/v2">anthropic</a>.<a href="https://pkg.go.dev/github.com/anthropics/anthropic-sdk-go/v2#PluginMarketplace">PluginMarketplace</a>], <a href="https://pkg.go.dev/builtin#error">error</a>)</code>
- <code title="post /v1/organizations/plugin_marketplaces/validate_archive">client.Organization.PluginMarketplaces.<a href="https://pkg.go.dev/github.com/anthropics/anthropic-sdk-go/v2#OrganizationPluginMarketplaceService.ValidateArchive">ValidateArchive</a>(ctx <a href="https://pkg.go.dev/context">context</a>.<a href="https://pkg.go.dev/context#Context">Context</a>, body <a href="https://pkg.go.dev/github.com/anthropics/anthropic-sdk-go/v2">anthropic</a>.<a href="https://pkg.go.dev/github.com/anthropics/anthropic-sdk-go/v2#OrganizationPluginMarketplaceValidateArchiveParams">OrganizationPluginMarketplaceValidateArchiveParams</a>) (\*<a href="https://pkg.go.dev/github.com/anthropics/anthropic-sdk-go/v2">anthropic</a>.<a href="https://pkg.go.dev/github.com/anthropics/anthropic-sdk-go/v2#PluginMarketplaceValidationReport">PluginMarketplaceValidationReport</a>, <a href="https://pkg.go.dev/builtin#error">error</a>)</code>
- <code title="post /v1/organizations/plugin_marketplaces/validate_repository">client.Organization.PluginMarketplaces.<a href="https://pkg.go.dev/github.com/anthropics/anthropic-sdk-go/v2#OrganizationPluginMarketplaceService.ValidateRepository">ValidateRepository</a>(ctx <a href="https://pkg.go.dev/context">context</a>.<a href="https://pkg.go.dev/context#Context">Context</a>, body <a href="https://pkg.go.dev/github.com/anthropics/anthropic-sdk-go/v2">anthropic</a>.<a href="https://pkg.go.dev/github.com/anthropics/anthropic-sdk-go/v2#OrganizationPluginMarketplaceValidateRepositoryParams">OrganizationPluginMarketplaceValidateRepositoryParams</a>) (\*<a href="https://pkg.go.dev/github.com/anthropics/anthropic-sdk-go/v2">anthropic</a>.<a href="https://pkg.go.dev/github.com/anthropics/anthropic-sdk-go/v2#PluginMarketplaceValidationReport">PluginMarketplaceValidationReport</a>, <a href="https://pkg.go.dev/builtin#error">error</a>)</code>

## TelemetryDestinations

Params Types:

- <a href="https://pkg.go.dev/github.com/anthropics/anthropic-sdk-go/v2">anthropic</a>.<a href="https://pkg.go.dev/github.com/anthropics/anthropic-sdk-go/v2#TelemetryDestinationContentMode">TelemetryDestinationContentMode</a>
- <a href="https://pkg.go.dev/github.com/anthropics/anthropic-sdk-go/v2">anthropic</a>.<a href="https://pkg.go.dev/github.com/anthropics/anthropic-sdk-go/v2#TelemetryDestinationStateDisabledParams">TelemetryDestinationStateDisabledParams</a>
- <a href="https://pkg.go.dev/github.com/anthropics/anthropic-sdk-go/v2">anthropic</a>.<a href="https://pkg.go.dev/github.com/anthropics/anthropic-sdk-go/v2#TelemetryDestinationStateEnabledParams">TelemetryDestinationStateEnabledParams</a>
- <a href="https://pkg.go.dev/github.com/anthropics/anthropic-sdk-go/v2">anthropic</a>.<a href="https://pkg.go.dev/github.com/anthropics/anthropic-sdk-go/v2#TelemetryDestinationStateParamsUnion">TelemetryDestinationStateParamsUnion</a>
- <a href="https://pkg.go.dev/github.com/anthropics/anthropic-sdk-go/v2">anthropic</a>.<a href="https://pkg.go.dev/github.com/anthropics/anthropic-sdk-go/v2#TelemetryDestinationTracesParams">TelemetryDestinationTracesParams</a>
- <a href="https://pkg.go.dev/github.com/anthropics/anthropic-sdk-go/v2">anthropic</a>.<a href="https://pkg.go.dev/github.com/anthropics/anthropic-sdk-go/v2#TelemetryDestinationWorkspacesAllParams">TelemetryDestinationWorkspacesAllParams</a>
- <a href="https://pkg.go.dev/github.com/anthropics/anthropic-sdk-go/v2">anthropic</a>.<a href="https://pkg.go.dev/github.com/anthropics/anthropic-sdk-go/v2#TelemetryDestinationWorkspacesExcludeParams">TelemetryDestinationWorkspacesExcludeParams</a>
- <a href="https://pkg.go.dev/github.com/anthropics/anthropic-sdk-go/v2">anthropic</a>.<a href="https://pkg.go.dev/github.com/anthropics/anthropic-sdk-go/v2#TelemetryDestinationWorkspacesIncludeParams">TelemetryDestinationWorkspacesIncludeParams</a>
- <a href="https://pkg.go.dev/github.com/anthropics/anthropic-sdk-go/v2">anthropic</a>.<a href="https://pkg.go.dev/github.com/anthropics/anthropic-sdk-go/v2#TelemetryDestinationWorkspacesParamsUnion">TelemetryDestinationWorkspacesParamsUnion</a>

Response Types:

- <a href="https://pkg.go.dev/github.com/anthropics/anthropic-sdk-go/v2">anthropic</a>.<a href="https://pkg.go.dev/github.com/anthropics/anthropic-sdk-go/v2#DeletedTelemetryDestination">DeletedTelemetryDestination</a>
- <a href="https://pkg.go.dev/github.com/anthropics/anthropic-sdk-go/v2">anthropic</a>.<a href="https://pkg.go.dev/github.com/anthropics/anthropic-sdk-go/v2#TelemetryDestination">TelemetryDestination</a>
- <a href="https://pkg.go.dev/github.com/anthropics/anthropic-sdk-go/v2">anthropic</a>.<a href="https://pkg.go.dev/github.com/anthropics/anthropic-sdk-go/v2#TelemetryDestinationContentMode">TelemetryDestinationContentMode</a>
- <a href="https://pkg.go.dev/github.com/anthropics/anthropic-sdk-go/v2">anthropic</a>.<a href="https://pkg.go.dev/github.com/anthropics/anthropic-sdk-go/v2#TelemetryDestinationDeliveryHealth">TelemetryDestinationDeliveryHealth</a>
- <a href="https://pkg.go.dev/github.com/anthropics/anthropic-sdk-go/v2">anthropic</a>.<a href="https://pkg.go.dev/github.com/anthropics/anthropic-sdk-go/v2#TelemetryDestinationDisabledReasonUnion">TelemetryDestinationDisabledReasonUnion</a>
- <a href="https://pkg.go.dev/github.com/anthropics/anthropic-sdk-go/v2">anthropic</a>.<a href="https://pkg.go.dev/github.com/anthropics/anthropic-sdk-go/v2#TelemetryDestinationDisabledReasonCaller">TelemetryDestinationDisabledReasonCaller</a>
- <a href="https://pkg.go.dev/github.com/anthropics/anthropic-sdk-go/v2">anthropic</a>.<a href="https://pkg.go.dev/github.com/anthropics/anthropic-sdk-go/v2#TelemetryDestinationDisabledReasonInvalidAddress">TelemetryDestinationDisabledReasonInvalidAddress</a>
- <a href="https://pkg.go.dev/github.com/anthropics/anthropic-sdk-go/v2">anthropic</a>.<a href="https://pkg.go.dev/github.com/anthropics/anthropic-sdk-go/v2#TelemetryDestinationDisabledReasonRedirect">TelemetryDestinationDisabledReasonRedirect</a>
- <a href="https://pkg.go.dev/github.com/anthropics/anthropic-sdk-go/v2">anthropic</a>.<a href="https://pkg.go.dev/github.com/anthropics/anthropic-sdk-go/v2#TelemetryDestinationDisabledReasonSustainedFailure">TelemetryDestinationDisabledReasonSustainedFailure</a>
- <a href="https://pkg.go.dev/github.com/anthropics/anthropic-sdk-go/v2">anthropic</a>.<a href="https://pkg.go.dev/github.com/anthropics/anthropic-sdk-go/v2#TelemetryDestinationSignalDeliveryHealth">TelemetryDestinationSignalDeliveryHealth</a>
- <a href="https://pkg.go.dev/github.com/anthropics/anthropic-sdk-go/v2">anthropic</a>.<a href="https://pkg.go.dev/github.com/anthropics/anthropic-sdk-go/v2#TelemetryDestinationStateUnion">TelemetryDestinationStateUnion</a>
- <a href="https://pkg.go.dev/github.com/anthropics/anthropic-sdk-go/v2">anthropic</a>.<a href="https://pkg.go.dev/github.com/anthropics/anthropic-sdk-go/v2#TelemetryDestinationStateDisabled">TelemetryDestinationStateDisabled</a>
- <a href="https://pkg.go.dev/github.com/anthropics/anthropic-sdk-go/v2">anthropic</a>.<a href="https://pkg.go.dev/github.com/anthropics/anthropic-sdk-go/v2#TelemetryDestinationStateEnabled">TelemetryDestinationStateEnabled</a>
- <a href="https://pkg.go.dev/github.com/anthropics/anthropic-sdk-go/v2">anthropic</a>.<a href="https://pkg.go.dev/github.com/anthropics/anthropic-sdk-go/v2#TelemetryDestinationTestFailure">TelemetryDestinationTestFailure</a>
- <a href="https://pkg.go.dev/github.com/anthropics/anthropic-sdk-go/v2">anthropic</a>.<a href="https://pkg.go.dev/github.com/anthropics/anthropic-sdk-go/v2#TelemetryDestinationTestResponse">TelemetryDestinationTestResponse</a>
- <a href="https://pkg.go.dev/github.com/anthropics/anthropic-sdk-go/v2">anthropic</a>.<a href="https://pkg.go.dev/github.com/anthropics/anthropic-sdk-go/v2#TelemetryDestinationTestResultUnion">TelemetryDestinationTestResultUnion</a>
- <a href="https://pkg.go.dev/github.com/anthropics/anthropic-sdk-go/v2">anthropic</a>.<a href="https://pkg.go.dev/github.com/anthropics/anthropic-sdk-go/v2#TelemetryDestinationTestSuccess">TelemetryDestinationTestSuccess</a>
- <a href="https://pkg.go.dev/github.com/anthropics/anthropic-sdk-go/v2">anthropic</a>.<a href="https://pkg.go.dev/github.com/anthropics/anthropic-sdk-go/v2#TelemetryDestinationTraces">TelemetryDestinationTraces</a>
- <a href="https://pkg.go.dev/github.com/anthropics/anthropic-sdk-go/v2">anthropic</a>.<a href="https://pkg.go.dev/github.com/anthropics/anthropic-sdk-go/v2#TelemetryDestinationWorkspacesUnion">TelemetryDestinationWorkspacesUnion</a>
- <a href="https://pkg.go.dev/github.com/anthropics/anthropic-sdk-go/v2">anthropic</a>.<a href="https://pkg.go.dev/github.com/anthropics/anthropic-sdk-go/v2#TelemetryDestinationWorkspacesAll">TelemetryDestinationWorkspacesAll</a>
- <a href="https://pkg.go.dev/github.com/anthropics/anthropic-sdk-go/v2">anthropic</a>.<a href="https://pkg.go.dev/github.com/anthropics/anthropic-sdk-go/v2#TelemetryDestinationWorkspacesExclude">TelemetryDestinationWorkspacesExclude</a>
- <a href="https://pkg.go.dev/github.com/anthropics/anthropic-sdk-go/v2">anthropic</a>.<a href="https://pkg.go.dev/github.com/anthropics/anthropic-sdk-go/v2#TelemetryDestinationWorkspacesInclude">TelemetryDestinationWorkspacesInclude</a>

Methods:

- <code title="post /v1/organizations/telemetry_destinations">client.Organization.TelemetryDestinations.<a href="https://pkg.go.dev/github.com/anthropics/anthropic-sdk-go/v2#OrganizationTelemetryDestinationService.New">New</a>(ctx <a href="https://pkg.go.dev/context">context</a>.<a href="https://pkg.go.dev/context#Context">Context</a>, body <a href="https://pkg.go.dev/github.com/anthropics/anthropic-sdk-go/v2">anthropic</a>.<a href="https://pkg.go.dev/github.com/anthropics/anthropic-sdk-go/v2#OrganizationTelemetryDestinationNewParams">OrganizationTelemetryDestinationNewParams</a>) (\*<a href="https://pkg.go.dev/github.com/anthropics/anthropic-sdk-go/v2">anthropic</a>.<a href="https://pkg.go.dev/github.com/anthropics/anthropic-sdk-go/v2#TelemetryDestination">TelemetryDestination</a>, <a href="https://pkg.go.dev/builtin#error">error</a>)</code>
- <code title="get /v1/organizations/telemetry_destinations/{destination_id}">client.Organization.TelemetryDestinations.<a href="https://pkg.go.dev/github.com/anthropics/anthropic-sdk-go/v2#OrganizationTelemetryDestinationService.Get">Get</a>(ctx <a href="https://pkg.go.dev/context">context</a>.<a href="https://pkg.go.dev/context#Context">Context</a>, destinationID <a href="https://pkg.go.dev/builtin#string">string</a>) (\*<a href="https://pkg.go.dev/github.com/anthropics/anthropic-sdk-go/v2">anthropic</a>.<a href="https://pkg.go.dev/github.com/anthropics/anthropic-sdk-go/v2#TelemetryDestination">TelemetryDestination</a>, <a href="https://pkg.go.dev/builtin#error">error</a>)</code>
- <code title="post /v1/organizations/telemetry_destinations/{destination_id}">client.Organization.TelemetryDestinations.<a href="https://pkg.go.dev/github.com/anthropics/anthropic-sdk-go/v2#OrganizationTelemetryDestinationService.Update">Update</a>(ctx <a href="https://pkg.go.dev/context">context</a>.<a href="https://pkg.go.dev/context#Context">Context</a>, destinationID <a href="https://pkg.go.dev/builtin#string">string</a>, body <a href="https://pkg.go.dev/github.com/anthropics/anthropic-sdk-go/v2">anthropic</a>.<a href="https://pkg.go.dev/github.com/anthropics/anthropic-sdk-go/v2#OrganizationTelemetryDestinationUpdateParams">OrganizationTelemetryDestinationUpdateParams</a>) (\*<a href="https://pkg.go.dev/github.com/anthropics/anthropic-sdk-go/v2">anthropic</a>.<a href="https://pkg.go.dev/github.com/anthropics/anthropic-sdk-go/v2#TelemetryDestination">TelemetryDestination</a>, <a href="https://pkg.go.dev/builtin#error">error</a>)</code>
- <code title="get /v1/organizations/telemetry_destinations">client.Organization.TelemetryDestinations.<a href="https://pkg.go.dev/github.com/anthropics/anthropic-sdk-go/v2#OrganizationTelemetryDestinationService.List">List</a>(ctx <a href="https://pkg.go.dev/context">context</a>.<a href="https://pkg.go.dev/context#Context">Context</a>, query <a href="https://pkg.go.dev/github.com/anthropics/anthropic-sdk-go/v2">anthropic</a>.<a href="https://pkg.go.dev/github.com/anthropics/anthropic-sdk-go/v2#OrganizationTelemetryDestinationListParams">OrganizationTelemetryDestinationListParams</a>) (\*<a href="https://pkg.go.dev/github.com/anthropics/anthropic-sdk-go/v2/packages/pagination">pagination</a>.<a href="https://pkg.go.dev/github.com/anthropics/anthropic-sdk-go/v2/packages/pagination#PageCursor">PageCursor</a>[<a href="https://pkg.go.dev/github.com/anthropics/anthropic-sdk-go/v2">anthropic</a>.<a href="https://pkg.go.dev/github.com/anthropics/anthropic-sdk-go/v2#TelemetryDestination">TelemetryDestination</a>], <a href="https://pkg.go.dev/builtin#error">error</a>)</code>
- <code title="delete /v1/organizations/telemetry_destinations/{destination_id}">client.Organization.TelemetryDestinations.<a href="https://pkg.go.dev/github.com/anthropics/anthropic-sdk-go/v2#OrganizationTelemetryDestinationService.Delete">Delete</a>(ctx <a href="https://pkg.go.dev/context">context</a>.<a href="https://pkg.go.dev/context#Context">Context</a>, destinationID <a href="https://pkg.go.dev/builtin#string">string</a>) (\*<a href="https://pkg.go.dev/github.com/anthropics/anthropic-sdk-go/v2">anthropic</a>.<a href="https://pkg.go.dev/github.com/anthropics/anthropic-sdk-go/v2#DeletedTelemetryDestination">DeletedTelemetryDestination</a>, <a href="https://pkg.go.dev/builtin#error">error</a>)</code>
- <code title="post /v1/organizations/telemetry_destinations/{destination_id}/test">client.Organization.TelemetryDestinations.<a href="https://pkg.go.dev/github.com/anthropics/anthropic-sdk-go/v2#OrganizationTelemetryDestinationService.Test">Test</a>(ctx <a href="https://pkg.go.dev/context">context</a>.<a href="https://pkg.go.dev/context#Context">Context</a>, destinationID <a href="https://pkg.go.dev/builtin#string">string</a>) (\*<a href="https://pkg.go.dev/github.com/anthropics/anthropic-sdk-go/v2">anthropic</a>.<a href="https://pkg.go.dev/github.com/anthropics/anthropic-sdk-go/v2#TelemetryDestinationTestResponse">TelemetryDestinationTestResponse</a>, <a href="https://pkg.go.dev/builtin#error">error</a>)</code>

### Workspaces

Response Types:

- <a href="https://pkg.go.dev/github.com/anthropics/anthropic-sdk-go/v2">anthropic</a>.<a href="https://pkg.go.dev/github.com/anthropics/anthropic-sdk-go/v2#DeletedTelemetryDestinationWorkspace">DeletedTelemetryDestinationWorkspace</a>
- <a href="https://pkg.go.dev/github.com/anthropics/anthropic-sdk-go/v2">anthropic</a>.<a href="https://pkg.go.dev/github.com/anthropics/anthropic-sdk-go/v2#TelemetryDestinationWorkspace">TelemetryDestinationWorkspace</a>

Methods:

- <code title="get /v1/organizations/telemetry_destinations/{destination_id}/workspaces">client.Organization.TelemetryDestinations.Workspaces.<a href="https://pkg.go.dev/github.com/anthropics/anthropic-sdk-go/v2#OrganizationTelemetryDestinationWorkspaceService.List">List</a>(ctx <a href="https://pkg.go.dev/context">context</a>.<a href="https://pkg.go.dev/context#Context">Context</a>, destinationID <a href="https://pkg.go.dev/builtin#string">string</a>, query <a href="https://pkg.go.dev/github.com/anthropics/anthropic-sdk-go/v2">anthropic</a>.<a href="https://pkg.go.dev/github.com/anthropics/anthropic-sdk-go/v2#OrganizationTelemetryDestinationWorkspaceListParams">OrganizationTelemetryDestinationWorkspaceListParams</a>) (\*<a href="https://pkg.go.dev/github.com/anthropics/anthropic-sdk-go/v2/packages/pagination">pagination</a>.<a href="https://pkg.go.dev/github.com/anthropics/anthropic-sdk-go/v2/packages/pagination#PageCursor">PageCursor</a>[<a href="https://pkg.go.dev/github.com/anthropics/anthropic-sdk-go/v2">anthropic</a>.<a href="https://pkg.go.dev/github.com/anthropics/anthropic-sdk-go/v2#TelemetryDestinationWorkspace">TelemetryDestinationWorkspace</a>], <a href="https://pkg.go.dev/builtin#error">error</a>)</code>
- <code title="post /v1/organizations/telemetry_destinations/{destination_id}/workspaces/{workspace_id}">client.Organization.TelemetryDestinations.Workspaces.<a href="https://pkg.go.dev/github.com/anthropics/anthropic-sdk-go/v2#OrganizationTelemetryDestinationWorkspaceService.Add">Add</a>(ctx <a href="https://pkg.go.dev/context">context</a>.<a href="https://pkg.go.dev/context#Context">Context</a>, workspaceID <a href="https://pkg.go.dev/builtin#string">string</a>, body <a href="https://pkg.go.dev/github.com/anthropics/anthropic-sdk-go/v2">anthropic</a>.<a href="https://pkg.go.dev/github.com/anthropics/anthropic-sdk-go/v2#OrganizationTelemetryDestinationWorkspaceAddParams">OrganizationTelemetryDestinationWorkspaceAddParams</a>) (\*<a href="https://pkg.go.dev/github.com/anthropics/anthropic-sdk-go/v2">anthropic</a>.<a href="https://pkg.go.dev/github.com/anthropics/anthropic-sdk-go/v2#TelemetryDestinationWorkspace">TelemetryDestinationWorkspace</a>, <a href="https://pkg.go.dev/builtin#error">error</a>)</code>
- <code title="delete /v1/organizations/telemetry_destinations/{destination_id}/workspaces/{workspace_id}">client.Organization.TelemetryDestinations.Workspaces.<a href="https://pkg.go.dev/github.com/anthropics/anthropic-sdk-go/v2#OrganizationTelemetryDestinationWorkspaceService.Remove">Remove</a>(ctx <a href="https://pkg.go.dev/context">context</a>.<a href="https://pkg.go.dev/context#Context">Context</a>, workspaceID <a href="https://pkg.go.dev/builtin#string">string</a>, body <a href="https://pkg.go.dev/github.com/anthropics/anthropic-sdk-go/v2">anthropic</a>.<a href="https://pkg.go.dev/github.com/anthropics/anthropic-sdk-go/v2#OrganizationTelemetryDestinationWorkspaceRemoveParams">OrganizationTelemetryDestinationWorkspaceRemoveParams</a>) (\*<a href="https://pkg.go.dev/github.com/anthropics/anthropic-sdk-go/v2">anthropic</a>.<a href="https://pkg.go.dev/github.com/anthropics/anthropic-sdk-go/v2#DeletedTelemetryDestinationWorkspace">DeletedTelemetryDestinationWorkspace</a>, <a href="https://pkg.go.dev/builtin#error">error</a>)</code>

## Academy

### Enrollments

Response Types:

- <a href="https://pkg.go.dev/github.com/anthropics/anthropic-sdk-go/v2">anthropic</a>.<a href="https://pkg.go.dev/github.com/anthropics/anthropic-sdk-go/v2#AcademyEnrollment">AcademyEnrollment</a>
- <a href="https://pkg.go.dev/github.com/anthropics/anthropic-sdk-go/v2">anthropic</a>.<a href="https://pkg.go.dev/github.com/anthropics/anthropic-sdk-go/v2#AcademyEnrollmentActorUnion">AcademyEnrollmentActorUnion</a>
- <a href="https://pkg.go.dev/github.com/anthropics/anthropic-sdk-go/v2">anthropic</a>.<a href="https://pkg.go.dev/github.com/anthropics/anthropic-sdk-go/v2#AcademyEnrollmentCompletedStatus">AcademyEnrollmentCompletedStatus</a>
- <a href="https://pkg.go.dev/github.com/anthropics/anthropic-sdk-go/v2">anthropic</a>.<a href="https://pkg.go.dev/github.com/anthropics/anthropic-sdk-go/v2#AcademyEnrollmentEnrolledStatus">AcademyEnrollmentEnrolledStatus</a>
- <a href="https://pkg.go.dev/github.com/anthropics/anthropic-sdk-go/v2">anthropic</a>.<a href="https://pkg.go.dev/github.com/anthropics/anthropic-sdk-go/v2#AcademyEnrollmentInProgressStatus">AcademyEnrollmentInProgressStatus</a>
- <a href="https://pkg.go.dev/github.com/anthropics/anthropic-sdk-go/v2">anthropic</a>.<a href="https://pkg.go.dev/github.com/anthropics/anthropic-sdk-go/v2#AcademyEnrollmentStatusUnion">AcademyEnrollmentStatusUnion</a>
- <a href="https://pkg.go.dev/github.com/anthropics/anthropic-sdk-go/v2">anthropic</a>.<a href="https://pkg.go.dev/github.com/anthropics/anthropic-sdk-go/v2#AcademyEnrollmentUserActor">AcademyEnrollmentUserActor</a>
- <a href="https://pkg.go.dev/github.com/anthropics/anthropic-sdk-go/v2">anthropic</a>.<a href="https://pkg.go.dev/github.com/anthropics/anthropic-sdk-go/v2#AcademyEnrollmentWithdrawnStatus">AcademyEnrollmentWithdrawnStatus</a>

Methods:

- <code title="get /v1/organizations/academy/enrollments">client.Organization.Academy.Enrollments.<a href="https://pkg.go.dev/github.com/anthropics/anthropic-sdk-go/v2#OrganizationAcademyEnrollmentService.List">List</a>(ctx <a href="https://pkg.go.dev/context">context</a>.<a href="https://pkg.go.dev/context#Context">Context</a>, query <a href="https://pkg.go.dev/github.com/anthropics/anthropic-sdk-go/v2">anthropic</a>.<a href="https://pkg.go.dev/github.com/anthropics/anthropic-sdk-go/v2#OrganizationAcademyEnrollmentListParams">OrganizationAcademyEnrollmentListParams</a>) (\*<a href="https://pkg.go.dev/github.com/anthropics/anthropic-sdk-go/v2/packages/pagination">pagination</a>.<a href="https://pkg.go.dev/github.com/anthropics/anthropic-sdk-go/v2/packages/pagination#PageCursor">PageCursor</a>[<a href="https://pkg.go.dev/github.com/anthropics/anthropic-sdk-go/v2">anthropic</a>.<a href="https://pkg.go.dev/github.com/anthropics/anthropic-sdk-go/v2#AcademyEnrollment">AcademyEnrollment</a>], <a href="https://pkg.go.dev/builtin#error">error</a>)</code>

# Beta

Params Types:

- <a href="https://pkg.go.dev/github.com/anthropics/anthropic-sdk-go/v2">anthropic</a>.<a href="https://pkg.go.dev/github.com/anthropics/anthropic-sdk-go/v2#AnthropicBeta">AnthropicBeta</a>
- <a href="https://pkg.go.dev/github.com/anthropics/anthropic-sdk-go/v2">anthropic</a>.<a href="https://pkg.go.dev/github.com/anthropics/anthropic-sdk-go/v2#BetaCurrency">BetaCurrency</a>
- <a href="https://pkg.go.dev/github.com/anthropics/anthropic-sdk-go/v2">anthropic</a>.<a href="https://pkg.go.dev/github.com/anthropics/anthropic-sdk-go/v2#BetaMonetaryAmountParam">BetaMonetaryAmountParam</a>

Response Types:

- <a href="https://pkg.go.dev/github.com/anthropics/anthropic-sdk-go/v2">anthropic</a>.<a href="https://pkg.go.dev/github.com/anthropics/anthropic-sdk-go/v2#BetaAPIErrorObject">BetaAPIErrorObject</a>
- <a href="https://pkg.go.dev/github.com/anthropics/anthropic-sdk-go/v2">anthropic</a>.<a href="https://pkg.go.dev/github.com/anthropics/anthropic-sdk-go/v2#BetaAuthenticationErrorObject">BetaAuthenticationErrorObject</a>
- <a href="https://pkg.go.dev/github.com/anthropics/anthropic-sdk-go/v2">anthropic</a>.<a href="https://pkg.go.dev/github.com/anthropics/anthropic-sdk-go/v2#BetaBillingErrorObject">BetaBillingErrorObject</a>
- <a href="https://pkg.go.dev/github.com/anthropics/anthropic-sdk-go/v2">anthropic</a>.<a href="https://pkg.go.dev/github.com/anthropics/anthropic-sdk-go/v2#BetaCMEKNotRuledOutErrorDetails">BetaCMEKNotRuledOutErrorDetails</a>
- <a href="https://pkg.go.dev/github.com/anthropics/anthropic-sdk-go/v2">anthropic</a>.<a href="https://pkg.go.dev/github.com/anthropics/anthropic-sdk-go/v2#BetaCMEKOperationUnsupportedErrorDetails">BetaCMEKOperationUnsupportedErrorDetails</a>
- <a href="https://pkg.go.dev/github.com/anthropics/anthropic-sdk-go/v2">anthropic</a>.<a href="https://pkg.go.dev/github.com/anthropics/anthropic-sdk-go/v2#BetaCredentialAlreadyExistsErrorDetails">BetaCredentialAlreadyExistsErrorDetails</a>
- <a href="https://pkg.go.dev/github.com/anthropics/anthropic-sdk-go/v2">anthropic</a>.<a href="https://pkg.go.dev/github.com/anthropics/anthropic-sdk-go/v2#BetaCredentialAuthRequiredErrorDetails">BetaCredentialAuthRequiredErrorDetails</a>
- <a href="https://pkg.go.dev/github.com/anthropics/anthropic-sdk-go/v2">anthropic</a>.<a href="https://pkg.go.dev/github.com/anthropics/anthropic-sdk-go/v2#BetaCredentialHostInUseErrorDetails">BetaCredentialHostInUseErrorDetails</a>
- <a href="https://pkg.go.dev/github.com/anthropics/anthropic-sdk-go/v2">anthropic</a>.<a href="https://pkg.go.dev/github.com/anthropics/anthropic-sdk-go/v2#BetaCredentialHostNotAllowedErrorDetails">BetaCredentialHostNotAllowedErrorDetails</a>
- <a href="https://pkg.go.dev/github.com/anthropics/anthropic-sdk-go/v2">anthropic</a>.<a href="https://pkg.go.dev/github.com/anthropics/anthropic-sdk-go/v2#BetaCredentialHostRestrictedErrorDetails">BetaCredentialHostRestrictedErrorDetails</a>
- <a href="https://pkg.go.dev/github.com/anthropics/anthropic-sdk-go/v2">anthropic</a>.<a href="https://pkg.go.dev/github.com/anthropics/anthropic-sdk-go/v2#BetaCredentialLimitExceededErrorDetails">BetaCredentialLimitExceededErrorDetails</a>
- <a href="https://pkg.go.dev/github.com/anthropics/anthropic-sdk-go/v2">anthropic</a>.<a href="https://pkg.go.dev/github.com/anthropics/anthropic-sdk-go/v2#BetaCredentialReadOnlyErrorDetails">BetaCredentialReadOnlyErrorDetails</a>
- <a href="https://pkg.go.dev/github.com/anthropics/anthropic-sdk-go/v2">anthropic</a>.<a href="https://pkg.go.dev/github.com/anthropics/anthropic-sdk-go/v2#BetaCurrency">BetaCurrency</a>
- <a href="https://pkg.go.dev/github.com/anthropics/anthropic-sdk-go/v2">anthropic</a>.<a href="https://pkg.go.dev/github.com/anthropics/anthropic-sdk-go/v2#BetaErrorObjectUnion">BetaErrorObjectUnion</a>
- <a href="https://pkg.go.dev/github.com/anthropics/anthropic-sdk-go/v2">anthropic</a>.<a href="https://pkg.go.dev/github.com/anthropics/anthropic-sdk-go/v2#BetaErrorResponse">BetaErrorResponse</a>
- <a href="https://pkg.go.dev/github.com/anthropics/anthropic-sdk-go/v2">anthropic</a>.<a href="https://pkg.go.dev/github.com/anthropics/anthropic-sdk-go/v2#BetaExternalKeyNotFoundErrorDetails">BetaExternalKeyNotFoundErrorDetails</a>
- <a href="https://pkg.go.dev/github.com/anthropics/anthropic-sdk-go/v2">anthropic</a>.<a href="https://pkg.go.dev/github.com/anthropics/anthropic-sdk-go/v2#BetaExternalKeyProviderMismatchErrorDetails">BetaExternalKeyProviderMismatchErrorDetails</a>
- <a href="https://pkg.go.dev/github.com/anthropics/anthropic-sdk-go/v2">anthropic</a>.<a href="https://pkg.go.dev/github.com/anthropics/anthropic-sdk-go/v2#BetaGatewayTimeoutErrorObject">BetaGatewayTimeoutErrorObject</a>
- <a href="https://pkg.go.dev/github.com/anthropics/anthropic-sdk-go/v2">anthropic</a>.<a href="https://pkg.go.dev/github.com/anthropics/anthropic-sdk-go/v2#BetaGCPProjectControlledByAnotherOrganizationErrorDetails">BetaGCPProjectControlledByAnotherOrganizationErrorDetails</a>
- <a href="https://pkg.go.dev/github.com/anthropics/anthropic-sdk-go/v2">anthropic</a>.<a href="https://pkg.go.dev/github.com/anthropics/anthropic-sdk-go/v2#BetaGCPProjectNotVerifiedErrorDetails">BetaGCPProjectNotVerifiedErrorDetails</a>
- <a href="https://pkg.go.dev/github.com/anthropics/anthropic-sdk-go/v2">anthropic</a>.<a href="https://pkg.go.dev/github.com/anthropics/anthropic-sdk-go/v2#BetaInvalidRequestErrorObject">BetaInvalidRequestErrorObject</a>
- <a href="https://pkg.go.dev/github.com/anthropics/anthropic-sdk-go/v2">anthropic</a>.<a href="https://pkg.go.dev/github.com/anthropics/anthropic-sdk-go/v2#BetaIPNotInAllowedRangeErrorDetails">BetaIPNotInAllowedRangeErrorDetails</a>
- <a href="https://pkg.go.dev/github.com/anthropics/anthropic-sdk-go/v2">anthropic</a>.<a href="https://pkg.go.dev/github.com/anthropics/anthropic-sdk-go/v2#BetaMCPServerNameInvalidErrorDetails">BetaMCPServerNameInvalidErrorDetails</a>
- <a href="https://pkg.go.dev/github.com/anthropics/anthropic-sdk-go/v2">anthropic</a>.<a href="https://pkg.go.dev/github.com/anthropics/anthropic-sdk-go/v2#BetaMonetaryAmount">BetaMonetaryAmount</a>
- <a href="https://pkg.go.dev/github.com/anthropics/anthropic-sdk-go/v2">anthropic</a>.<a href="https://pkg.go.dev/github.com/anthropics/anthropic-sdk-go/v2#BetaNotFoundErrorObject">BetaNotFoundErrorObject</a>
- <a href="https://pkg.go.dev/github.com/anthropics/anthropic-sdk-go/v2">anthropic</a>.<a href="https://pkg.go.dev/github.com/anthropics/anthropic-sdk-go/v2#BetaOrganizationMCPServersDisabledErrorDetails">BetaOrganizationMCPServersDisabledErrorDetails</a>
- <a href="https://pkg.go.dev/github.com/anthropics/anthropic-sdk-go/v2">anthropic</a>.<a href="https://pkg.go.dev/github.com/anthropics/anthropic-sdk-go/v2#BetaOrganizationNotEnrolledInBetaErrorDetails">BetaOrganizationNotEnrolledInBetaErrorDetails</a>
- <a href="https://pkg.go.dev/github.com/anthropics/anthropic-sdk-go/v2">anthropic</a>.<a href="https://pkg.go.dev/github.com/anthropics/anthropic-sdk-go/v2#BetaOverloadedErrorObject">BetaOverloadedErrorObject</a>
- <a href="https://pkg.go.dev/github.com/anthropics/anthropic-sdk-go/v2">anthropic</a>.<a href="https://pkg.go.dev/github.com/anthropics/anthropic-sdk-go/v2#BetaPermissionErrorObject">BetaPermissionErrorObject</a>
- <a href="https://pkg.go.dev/github.com/anthropics/anthropic-sdk-go/v2">anthropic</a>.<a href="https://pkg.go.dev/github.com/anthropics/anthropic-sdk-go/v2#BetaRateLimitErrorObject">BetaRateLimitErrorObject</a>
- <a href="https://pkg.go.dev/github.com/anthropics/anthropic-sdk-go/v2">anthropic</a>.<a href="https://pkg.go.dev/github.com/anthropics/anthropic-sdk-go/v2#BetaRegionNotSupportedErrorDetails">BetaRegionNotSupportedErrorDetails</a>
- <a href="https://pkg.go.dev/github.com/anthropics/anthropic-sdk-go/v2">anthropic</a>.<a href="https://pkg.go.dev/github.com/anthropics/anthropic-sdk-go/v2#BetaRemoteSessionsNotEnabledErrorDetails">BetaRemoteSessionsNotEnabledErrorDetails</a>
- <a href="https://pkg.go.dev/github.com/anthropics/anthropic-sdk-go/v2">anthropic</a>.<a href="https://pkg.go.dev/github.com/anthropics/anthropic-sdk-go/v2#BetaRequestBodyTimeoutErrorDetails">BetaRequestBodyTimeoutErrorDetails</a>
- <a href="https://pkg.go.dev/github.com/anthropics/anthropic-sdk-go/v2">anthropic</a>.<a href="https://pkg.go.dev/github.com/anthropics/anthropic-sdk-go/v2#BetaStorageInUseErrorDetails">BetaStorageInUseErrorDetails</a>
- <a href="https://pkg.go.dev/github.com/anthropics/anthropic-sdk-go/v2">anthropic</a>.<a href="https://pkg.go.dev/github.com/anthropics/anthropic-sdk-go/v2#BetaStorageNotApprovedErrorDetails">BetaStorageNotApprovedErrorDetails</a>

## Models

Response Types:

- <a href="https://pkg.go.dev/github.com/anthropics/anthropic-sdk-go/v2">anthropic</a>.<a href="https://pkg.go.dev/github.com/anthropics/anthropic-sdk-go/v2#BetaCapabilitySupport">BetaCapabilitySupport</a>
- <a href="https://pkg.go.dev/github.com/anthropics/anthropic-sdk-go/v2">anthropic</a>.<a href="https://pkg.go.dev/github.com/anthropics/anthropic-sdk-go/v2#BetaCompactionCapability">BetaCompactionCapability</a>
- <a href="https://pkg.go.dev/github.com/anthropics/anthropic-sdk-go/v2">anthropic</a>.<a href="https://pkg.go.dev/github.com/anthropics/anthropic-sdk-go/v2#BetaContextManagementCapability">BetaContextManagementCapability</a>
- <a href="https://pkg.go.dev/github.com/anthropics/anthropic-sdk-go/v2">anthropic</a>.<a href="https://pkg.go.dev/github.com/anthropics/anthropic-sdk-go/v2#BetaEffortCapability">BetaEffortCapability</a>
- <a href="https://pkg.go.dev/github.com/anthropics/anthropic-sdk-go/v2">anthropic</a>.<a href="https://pkg.go.dev/github.com/anthropics/anthropic-sdk-go/v2#BetaModelCapabilities">BetaModelCapabilities</a>
- <a href="https://pkg.go.dev/github.com/anthropics/anthropic-sdk-go/v2">anthropic</a>.<a href="https://pkg.go.dev/github.com/anthropics/anthropic-sdk-go/v2#BetaModelInfo">BetaModelInfo</a>
- <a href="https://pkg.go.dev/github.com/anthropics/anthropic-sdk-go/v2">anthropic</a>.<a href="https://pkg.go.dev/github.com/anthropics/anthropic-sdk-go/v2#BetaModelLine">BetaModelLine</a>
- <a href="https://pkg.go.dev/github.com/anthropics/anthropic-sdk-go/v2">anthropic</a>.<a href="https://pkg.go.dev/github.com/anthropics/anthropic-sdk-go/v2#BetaServerToolsCapability">BetaServerToolsCapability</a>
- <a href="https://pkg.go.dev/github.com/anthropics/anthropic-sdk-go/v2">anthropic</a>.<a href="https://pkg.go.dev/github.com/anthropics/anthropic-sdk-go/v2#BetaThinkingCapability">BetaThinkingCapability</a>
- <a href="https://pkg.go.dev/github.com/anthropics/anthropic-sdk-go/v2">anthropic</a>.<a href="https://pkg.go.dev/github.com/anthropics/anthropic-sdk-go/v2#BetaThinkingTypes">BetaThinkingTypes</a>

Methods:

- <code title="get /v1/models/{model_id}">client.Beta.Models.<a href="https://pkg.go.dev/github.com/anthropics/anthropic-sdk-go/v2#BetaModelService.Get">Get</a>(ctx <a href="https://pkg.go.dev/context">context</a>.<a href="https://pkg.go.dev/context#Context">Context</a>, modelID <a href="https://pkg.go.dev/builtin#string">string</a>, query <a href="https://pkg.go.dev/github.com/anthropics/anthropic-sdk-go/v2">anthropic</a>.<a href="https://pkg.go.dev/github.com/anthropics/anthropic-sdk-go/v2#BetaModelGetParams">BetaModelGetParams</a>) (\*<a href="https://pkg.go.dev/github.com/anthropics/anthropic-sdk-go/v2">anthropic</a>.<a href="https://pkg.go.dev/github.com/anthropics/anthropic-sdk-go/v2#BetaModelInfo">BetaModelInfo</a>, <a href="https://pkg.go.dev/builtin#error">error</a>)</code>
- <code title="get /v1/models">client.Beta.Models.<a href="https://pkg.go.dev/github.com/anthropics/anthropic-sdk-go/v2#BetaModelService.List">List</a>(ctx <a href="https://pkg.go.dev/context">context</a>.<a href="https://pkg.go.dev/context#Context">Context</a>, params <a href="https://pkg.go.dev/github.com/anthropics/anthropic-sdk-go/v2">anthropic</a>.<a href="https://pkg.go.dev/github.com/anthropics/anthropic-sdk-go/v2#BetaModelListParams">BetaModelListParams</a>) (\*<a href="https://pkg.go.dev/github.com/anthropics/anthropic-sdk-go/v2/packages/pagination">pagination</a>.<a href="https://pkg.go.dev/github.com/anthropics/anthropic-sdk-go/v2/packages/pagination#Page">Page</a>[<a href="https://pkg.go.dev/github.com/anthropics/anthropic-sdk-go/v2">anthropic</a>.<a href="https://pkg.go.dev/github.com/anthropics/anthropic-sdk-go/v2#BetaModelInfo">BetaModelInfo</a>], <a href="https://pkg.go.dev/builtin#error">error</a>)</code>

## Messages

Params Types:

- <a href="https://pkg.go.dev/github.com/anthropics/anthropic-sdk-go/v2">anthropic</a>.<a href="https://pkg.go.dev/github.com/anthropics/anthropic-sdk-go/v2#BetaAdvisorRedactedResultBlockParam">BetaAdvisorRedactedResultBlockParam</a>
- <a href="https://pkg.go.dev/github.com/anthropics/anthropic-sdk-go/v2">anthropic</a>.<a href="https://pkg.go.dev/github.com/anthropics/anthropic-sdk-go/v2#BetaAdvisorResultBlockParam">BetaAdvisorResultBlockParam</a>
- <a href="https://pkg.go.dev/github.com/anthropics/anthropic-sdk-go/v2">anthropic</a>.<a href="https://pkg.go.dev/github.com/anthropics/anthropic-sdk-go/v2#BetaAdvisorTool20260301Param">BetaAdvisorTool20260301Param</a>
- <a href="https://pkg.go.dev/github.com/anthropics/anthropic-sdk-go/v2">anthropic</a>.<a href="https://pkg.go.dev/github.com/anthropics/anthropic-sdk-go/v2#BetaAdvisorToolResultBlockParam">BetaAdvisorToolResultBlockParam</a>
- <a href="https://pkg.go.dev/github.com/anthropics/anthropic-sdk-go/v2">anthropic</a>.<a href="https://pkg.go.dev/github.com/anthropics/anthropic-sdk-go/v2#BetaAdvisorToolResultErrorParam">BetaAdvisorToolResultErrorParam</a>
- <a href="https://pkg.go.dev/github.com/anthropics/anthropic-sdk-go/v2">anthropic</a>.<a href="https://pkg.go.dev/github.com/anthropics/anthropic-sdk-go/v2#BetaAllThinkingTurnsParam">BetaAllThinkingTurnsParam</a>
- <a href="https://pkg.go.dev/github.com/anthropics/anthropic-sdk-go/v2">anthropic</a>.<a href="https://pkg.go.dev/github.com/anthropics/anthropic-sdk-go/v2#BetaAssistantMessageParam">BetaAssistantMessageParam</a>
- <a href="https://pkg.go.dev/github.com/anthropics/anthropic-sdk-go/v2">anthropic</a>.<a href="https://pkg.go.dev/github.com/anthropics/anthropic-sdk-go/v2#BetaBase64ImageSourceParam">BetaBase64ImageSourceParam</a>
- <a href="https://pkg.go.dev/github.com/anthropics/anthropic-sdk-go/v2">anthropic</a>.<a href="https://pkg.go.dev/github.com/anthropics/anthropic-sdk-go/v2#BetaBase64PDFSourceParam">BetaBase64PDFSourceParam</a>
- <a href="https://pkg.go.dev/github.com/anthropics/anthropic-sdk-go/v2">anthropic</a>.<a href="https://pkg.go.dev/github.com/anthropics/anthropic-sdk-go/v2#BetaBashCodeExecutionOutputBlockParam">BetaBashCodeExecutionOutputBlockParam</a>
- <a href="https://pkg.go.dev/github.com/anthropics/anthropic-sdk-go/v2">anthropic</a>.<a href="https://pkg.go.dev/github.com/anthropics/anthropic-sdk-go/v2#BetaBashCodeExecutionResultBlockParam">BetaBashCodeExecutionResultBlockParam</a>
- <a href="https://pkg.go.dev/github.com/anthropics/anthropic-sdk-go/v2">anthropic</a>.<a href="https://pkg.go.dev/github.com/anthropics/anthropic-sdk-go/v2#BetaBashCodeExecutionToolResultBlockParam">BetaBashCodeExecutionToolResultBlockParam</a>
- <a href="https://pkg.go.dev/github.com/anthropics/anthropic-sdk-go/v2">anthropic</a>.<a href="https://pkg.go.dev/github.com/anthropics/anthropic-sdk-go/v2#BetaBashCodeExecutionToolResultErrorParam">BetaBashCodeExecutionToolResultErrorParam</a>
- <a href="https://pkg.go.dev/github.com/anthropics/anthropic-sdk-go/v2">anthropic</a>.<a href="https://pkg.go.dev/github.com/anthropics/anthropic-sdk-go/v2#BetaBillTo">BetaBillTo</a>
- <a href="https://pkg.go.dev/github.com/anthropics/anthropic-sdk-go/v2">anthropic</a>.<a href="https://pkg.go.dev/github.com/anthropics/anthropic-sdk-go/v2#BetaBillingPolicyParam">BetaBillingPolicyParam</a>
- <a href="https://pkg.go.dev/github.com/anthropics/anthropic-sdk-go/v2">anthropic</a>.<a href="https://pkg.go.dev/github.com/anthropics/anthropic-sdk-go/v2#BetaBrowserCloseTabConfigParam">BetaBrowserCloseTabConfigParam</a>
- <a href="https://pkg.go.dev/github.com/anthropics/anthropic-sdk-go/v2">anthropic</a>.<a href="https://pkg.go.dev/github.com/anthropics/anthropic-sdk-go/v2#BetaBrowserDoubleClickConfigParam">BetaBrowserDoubleClickConfigParam</a>
- <a href="https://pkg.go.dev/github.com/anthropics/anthropic-sdk-go/v2">anthropic</a>.<a href="https://pkg.go.dev/github.com/anthropics/anthropic-sdk-go/v2#BetaBrowserFileUploadConfigParam">BetaBrowserFileUploadConfigParam</a>
- <a href="https://pkg.go.dev/github.com/anthropics/anthropic-sdk-go/v2">anthropic</a>.<a href="https://pkg.go.dev/github.com/anthropics/anthropic-sdk-go/v2#BetaBrowserFindConfigParam">BetaBrowserFindConfigParam</a>
- <a href="https://pkg.go.dev/github.com/anthropics/anthropic-sdk-go/v2">anthropic</a>.<a href="https://pkg.go.dev/github.com/anthropics/anthropic-sdk-go/v2#BetaBrowserFormInputConfigParam">BetaBrowserFormInputConfigParam</a>
- <a href="https://pkg.go.dev/github.com/anthropics/anthropic-sdk-go/v2">anthropic</a>.<a href="https://pkg.go.dev/github.com/anthropics/anthropic-sdk-go/v2#BetaBrowserGetPageTextConfigParam">BetaBrowserGetPageTextConfigParam</a>
- <a href="https://pkg.go.dev/github.com/anthropics/anthropic-sdk-go/v2">anthropic</a>.<a href="https://pkg.go.dev/github.com/anthropics/anthropic-sdk-go/v2#BetaBrowserHoldKeyConfigParam">BetaBrowserHoldKeyConfigParam</a>
- <a href="https://pkg.go.dev/github.com/anthropics/anthropic-sdk-go/v2">anthropic</a>.<a href="https://pkg.go.dev/github.com/anthropics/anthropic-sdk-go/v2#BetaBrowserHoverConfigParam">BetaBrowserHoverConfigParam</a>
- <a href="https://pkg.go.dev/github.com/anthropics/anthropic-sdk-go/v2">anthropic</a>.<a href="https://pkg.go.dev/github.com/anthropics/anthropic-sdk-go/v2#BetaBrowserJavascriptExecConfigParam">BetaBrowserJavascriptExecConfigParam</a>
- <a href="https://pkg.go.dev/github.com/anthropics/anthropic-sdk-go/v2">anthropic</a>.<a href="https://pkg.go.dev/github.com/anthropics/anthropic-sdk-go/v2#BetaBrowserKeyConfigParam">BetaBrowserKeyConfigParam</a>
- <a href="https://pkg.go.dev/github.com/anthropics/anthropic-sdk-go/v2">anthropic</a>.<a href="https://pkg.go.dev/github.com/anthropics/anthropic-sdk-go/v2#BetaBrowserLeftClickConfigParam">BetaBrowserLeftClickConfigParam</a>
- <a href="https://pkg.go.dev/github.com/anthropics/anthropic-sdk-go/v2">anthropic</a>.<a href="https://pkg.go.dev/github.com/anthropics/anthropic-sdk-go/v2#BetaBrowserLeftClickDragConfigParam">BetaBrowserLeftClickDragConfigParam</a>
- <a href="https://pkg.go.dev/github.com/anthropics/anthropic-sdk-go/v2">anthropic</a>.<a href="https://pkg.go.dev/github.com/anthropics/anthropic-sdk-go/v2#BetaBrowserLeftMouseDownConfigParam">BetaBrowserLeftMouseDownConfigParam</a>
- <a href="https://pkg.go.dev/github.com/anthropics/anthropic-sdk-go/v2">anthropic</a>.<a href="https://pkg.go.dev/github.com/anthropics/anthropic-sdk-go/v2#BetaBrowserLeftMouseUpConfigParam">BetaBrowserLeftMouseUpConfigParam</a>
- <a href="https://pkg.go.dev/github.com/anthropics/anthropic-sdk-go/v2">anthropic</a>.<a href="https://pkg.go.dev/github.com/anthropics/anthropic-sdk-go/v2#BetaBrowserListTabsConfigParam">BetaBrowserListTabsConfigParam</a>
- <a href="https://pkg.go.dev/github.com/anthropics/anthropic-sdk-go/v2">anthropic</a>.<a href="https://pkg.go.dev/github.com/anthropics/anthropic-sdk-go/v2#BetaBrowserMiddleClickConfigParam">BetaBrowserMiddleClickConfigParam</a>
- <a href="https://pkg.go.dev/github.com/anthropics/anthropic-sdk-go/v2">anthropic</a>.<a href="https://pkg.go.dev/github.com/anthropics/anthropic-sdk-go/v2#BetaBrowserMouseMoveConfigParam">BetaBrowserMouseMoveConfigParam</a>
- <a href="https://pkg.go.dev/github.com/anthropics/anthropic-sdk-go/v2">anthropic</a>.<a href="https://pkg.go.dev/github.com/anthropics/anthropic-sdk-go/v2#BetaBrowserNavigateConfigParam">BetaBrowserNavigateConfigParam</a>
- <a href="https://pkg.go.dev/github.com/anthropics/anthropic-sdk-go/v2">anthropic</a>.<a href="https://pkg.go.dev/github.com/anthropics/anthropic-sdk-go/v2#BetaBrowserNewTabConfigParam">BetaBrowserNewTabConfigParam</a>
- <a href="https://pkg.go.dev/github.com/anthropics/anthropic-sdk-go/v2">anthropic</a>.<a href="https://pkg.go.dev/github.com/anthropics/anthropic-sdk-go/v2#BetaBrowserReadConsoleConfigParam">BetaBrowserReadConsoleConfigParam</a>
- <a href="https://pkg.go.dev/github.com/anthropics/anthropic-sdk-go/v2">anthropic</a>.<a href="https://pkg.go.dev/github.com/anthropics/anthropic-sdk-go/v2#BetaBrowserReadNetworkConfigParam">BetaBrowserReadNetworkConfigParam</a>
- <a href="https://pkg.go.dev/github.com/anthropics/anthropic-sdk-go/v2">anthropic</a>.<a href="https://pkg.go.dev/github.com/anthropics/anthropic-sdk-go/v2#BetaBrowserReadPageConfigParam">BetaBrowserReadPageConfigParam</a>
- <a href="https://pkg.go.dev/github.com/anthropics/anthropic-sdk-go/v2">anthropic</a>.<a href="https://pkg.go.dev/github.com/anthropics/anthropic-sdk-go/v2#BetaBrowserRightClickConfigParam">BetaBrowserRightClickConfigParam</a>
- <a href="https://pkg.go.dev/github.com/anthropics/anthropic-sdk-go/v2">anthropic</a>.<a href="https://pkg.go.dev/github.com/anthropics/anthropic-sdk-go/v2#BetaBrowserScreenshotConfigParam">BetaBrowserScreenshotConfigParam</a>
- <a href="https://pkg.go.dev/github.com/anthropics/anthropic-sdk-go/v2">anthropic</a>.<a href="https://pkg.go.dev/github.com/anthropics/anthropic-sdk-go/v2#BetaBrowserScrollConfigParam">BetaBrowserScrollConfigParam</a>
- <a href="https://pkg.go.dev/github.com/anthropics/anthropic-sdk-go/v2">anthropic</a>.<a href="https://pkg.go.dev/github.com/anthropics/anthropic-sdk-go/v2#BetaBrowserScrollToConfigParam">BetaBrowserScrollToConfigParam</a>
- <a href="https://pkg.go.dev/github.com/anthropics/anthropic-sdk-go/v2">anthropic</a>.<a href="https://pkg.go.dev/github.com/anthropics/anthropic-sdk-go/v2#BetaBrowserStateBlockParam">BetaBrowserStateBlockParam</a>
- <a href="https://pkg.go.dev/github.com/anthropics/anthropic-sdk-go/v2">anthropic</a>.<a href="https://pkg.go.dev/github.com/anthropics/anthropic-sdk-go/v2#BetaBrowserStateChangeUnionParam">BetaBrowserStateChangeUnionParam</a>
- <a href="https://pkg.go.dev/github.com/anthropics/anthropic-sdk-go/v2">anthropic</a>.<a href="https://pkg.go.dev/github.com/anthropics/anthropic-sdk-go/v2#BetaBrowserStateChangeDownloadCompletedParam">BetaBrowserStateChangeDownloadCompletedParam</a>
- <a href="https://pkg.go.dev/github.com/anthropics/anthropic-sdk-go/v2">anthropic</a>.<a href="https://pkg.go.dev/github.com/anthropics/anthropic-sdk-go/v2#BetaBrowserStateChangeDownloadFailedParam">BetaBrowserStateChangeDownloadFailedParam</a>
- <a href="https://pkg.go.dev/github.com/anthropics/anthropic-sdk-go/v2">anthropic</a>.<a href="https://pkg.go.dev/github.com/anthropics/anthropic-sdk-go/v2#BetaBrowserStateChangeDownloadStartedParam">BetaBrowserStateChangeDownloadStartedParam</a>
- <a href="https://pkg.go.dev/github.com/anthropics/anthropic-sdk-go/v2">anthropic</a>.<a href="https://pkg.go.dev/github.com/anthropics/anthropic-sdk-go/v2#BetaBrowserStateChangeTabOpenedParam">BetaBrowserStateChangeTabOpenedParam</a>
- <a href="https://pkg.go.dev/github.com/anthropics/anthropic-sdk-go/v2">anthropic</a>.<a href="https://pkg.go.dev/github.com/anthropics/anthropic-sdk-go/v2#BetaBrowserStateTabEntryParam">BetaBrowserStateTabEntryParam</a>
- <a href="https://pkg.go.dev/github.com/anthropics/anthropic-sdk-go/v2">anthropic</a>.<a href="https://pkg.go.dev/github.com/anthropics/anthropic-sdk-go/v2#BetaBrowserSwitchTabConfigParam">BetaBrowserSwitchTabConfigParam</a>
- <a href="https://pkg.go.dev/github.com/anthropics/anthropic-sdk-go/v2">anthropic</a>.<a href="https://pkg.go.dev/github.com/anthropics/anthropic-sdk-go/v2#BetaBrowserToolset20260801Param">BetaBrowserToolset20260801Param</a>
- <a href="https://pkg.go.dev/github.com/anthropics/anthropic-sdk-go/v2">anthropic</a>.<a href="https://pkg.go.dev/github.com/anthropics/anthropic-sdk-go/v2#BetaBrowserToolsetConfigsParam">BetaBrowserToolsetConfigsParam</a>
- <a href="https://pkg.go.dev/github.com/anthropics/anthropic-sdk-go/v2">anthropic</a>.<a href="https://pkg.go.dev/github.com/anthropics/anthropic-sdk-go/v2#BetaBrowserTripleClickConfigParam">BetaBrowserTripleClickConfigParam</a>
- <a href="https://pkg.go.dev/github.com/anthropics/anthropic-sdk-go/v2">anthropic</a>.<a href="https://pkg.go.dev/github.com/anthropics/anthropic-sdk-go/v2#BetaBrowserTypeConfigParam">BetaBrowserTypeConfigParam</a>
- <a href="https://pkg.go.dev/github.com/anthropics/anthropic-sdk-go/v2">anthropic</a>.<a href="https://pkg.go.dev/github.com/anthropics/anthropic-sdk-go/v2#BetaBrowserWaitConfigParam">BetaBrowserWaitConfigParam</a>
- <a href="https://pkg.go.dev/github.com/anthropics/anthropic-sdk-go/v2">anthropic</a>.<a href="https://pkg.go.dev/github.com/anthropics/anthropic-sdk-go/v2#BetaBrowserZoomConfigParam">BetaBrowserZoomConfigParam</a>
- <a href="https://pkg.go.dev/github.com/anthropics/anthropic-sdk-go/v2">anthropic</a>.<a href="https://pkg.go.dev/github.com/anthropics/anthropic-sdk-go/v2#BetaCacheControlEphemeralParam">BetaCacheControlEphemeralParam</a>
- <a href="https://pkg.go.dev/github.com/anthropics/anthropic-sdk-go/v2">anthropic</a>.<a href="https://pkg.go.dev/github.com/anthropics/anthropic-sdk-go/v2#BetaCitationCharLocationParam">BetaCitationCharLocationParam</a>
- <a href="https://pkg.go.dev/github.com/anthropics/anthropic-sdk-go/v2">anthropic</a>.<a href="https://pkg.go.dev/github.com/anthropics/anthropic-sdk-go/v2#BetaCitationContentBlockLocationParam">BetaCitationContentBlockLocationParam</a>
- <a href="https://pkg.go.dev/github.com/anthropics/anthropic-sdk-go/v2">anthropic</a>.<a href="https://pkg.go.dev/github.com/anthropics/anthropic-sdk-go/v2#BetaCitationPageLocationParam">BetaCitationPageLocationParam</a>
- <a href="https://pkg.go.dev/github.com/anthropics/anthropic-sdk-go/v2">anthropic</a>.<a href="https://pkg.go.dev/github.com/anthropics/anthropic-sdk-go/v2#BetaCitationSearchResultLocationParam">BetaCitationSearchResultLocationParam</a>
- <a href="https://pkg.go.dev/github.com/anthropics/anthropic-sdk-go/v2">anthropic</a>.<a href="https://pkg.go.dev/github.com/anthropics/anthropic-sdk-go/v2#BetaCitationWebSearchResultLocationParam">BetaCitationWebSearchResultLocationParam</a>
- <a href="https://pkg.go.dev/github.com/anthropics/anthropic-sdk-go/v2">anthropic</a>.<a href="https://pkg.go.dev/github.com/anthropics/anthropic-sdk-go/v2#BetaCitationsConfigParam">BetaCitationsConfigParam</a>
- <a href="https://pkg.go.dev/github.com/anthropics/anthropic-sdk-go/v2">anthropic</a>.<a href="https://pkg.go.dev/github.com/anthropics/anthropic-sdk-go/v2#BetaClearThinking20251015EditParam">BetaClearThinking20251015EditParam</a>
- <a href="https://pkg.go.dev/github.com/anthropics/anthropic-sdk-go/v2">anthropic</a>.<a href="https://pkg.go.dev/github.com/anthropics/anthropic-sdk-go/v2#BetaClearToolUses20250919EditParam">BetaClearToolUses20250919EditParam</a>
- <a href="https://pkg.go.dev/github.com/anthropics/anthropic-sdk-go/v2">anthropic</a>.<a href="https://pkg.go.dev/github.com/anthropics/anthropic-sdk-go/v2#BetaCodeExecutionOutputBlockParam">BetaCodeExecutionOutputBlockParam</a>
- <a href="https://pkg.go.dev/github.com/anthropics/anthropic-sdk-go/v2">anthropic</a>.<a href="https://pkg.go.dev/github.com/anthropics/anthropic-sdk-go/v2#BetaCodeExecutionResultBlockParam">BetaCodeExecutionResultBlockParam</a>
- <a href="https://pkg.go.dev/github.com/anthropics/anthropic-sdk-go/v2">anthropic</a>.<a href="https://pkg.go.dev/github.com/anthropics/anthropic-sdk-go/v2#BetaCodeExecutionTool20250522Param">BetaCodeExecutionTool20250522Param</a>
- <a href="https://pkg.go.dev/github.com/anthropics/anthropic-sdk-go/v2">anthropic</a>.<a href="https://pkg.go.dev/github.com/anthropics/anthropic-sdk-go/v2#BetaCodeExecutionTool20250825Param">BetaCodeExecutionTool20250825Param</a>
- <a href="https://pkg.go.dev/github.com/anthropics/anthropic-sdk-go/v2">anthropic</a>.<a href="https://pkg.go.dev/github.com/anthropics/anthropic-sdk-go/v2#BetaCodeExecutionTool20260120Param">BetaCodeExecutionTool20260120Param</a>
- <a href="https://pkg.go.dev/github.com/anthropics/anthropic-sdk-go/v2">anthropic</a>.<a href="https://pkg.go.dev/github.com/anthropics/anthropic-sdk-go/v2#BetaCodeExecutionTool20260521Param">BetaCodeExecutionTool20260521Param</a>
- <a href="https://pkg.go.dev/github.com/anthropics/anthropic-sdk-go/v2">anthropic</a>.<a href="https://pkg.go.dev/github.com/anthropics/anthropic-sdk-go/v2#BetaCodeExecutionToolResultBlockParam">BetaCodeExecutionToolResultBlockParam</a>
- <a href="https://pkg.go.dev/github.com/anthropics/anthropic-sdk-go/v2">anthropic</a>.<a href="https://pkg.go.dev/github.com/anthropics/anthropic-sdk-go/v2#BetaCodeExecutionToolResultBlockParamContentUnion">BetaCodeExecutionToolResultBlockParamContentUnion</a>
- <a href="https://pkg.go.dev/github.com/anthropics/anthropic-sdk-go/v2">anthropic</a>.<a href="https://pkg.go.dev/github.com/anthropics/anthropic-sdk-go/v2#BetaCodeExecutionToolResultErrorCode">BetaCodeExecutionToolResultErrorCode</a>
- <a href="https://pkg.go.dev/github.com/anthropics/anthropic-sdk-go/v2">anthropic</a>.<a href="https://pkg.go.dev/github.com/anthropics/anthropic-sdk-go/v2#BetaCodeExecutionToolResultErrorParam">BetaCodeExecutionToolResultErrorParam</a>
- <a href="https://pkg.go.dev/github.com/anthropics/anthropic-sdk-go/v2">anthropic</a>.<a href="https://pkg.go.dev/github.com/anthropics/anthropic-sdk-go/v2#BetaCompact20260112EditParam">BetaCompact20260112EditParam</a>
- <a href="https://pkg.go.dev/github.com/anthropics/anthropic-sdk-go/v2">anthropic</a>.<a href="https://pkg.go.dev/github.com/anthropics/anthropic-sdk-go/v2#BetaCompactionBlockParam">BetaCompactionBlockParam</a>
- <a href="https://pkg.go.dev/github.com/anthropics/anthropic-sdk-go/v2">anthropic</a>.<a href="https://pkg.go.dev/github.com/anthropics/anthropic-sdk-go/v2#BetaCompactionConfigUnionParam">BetaCompactionConfigUnionParam</a>
- <a href="https://pkg.go.dev/github.com/anthropics/anthropic-sdk-go/v2">anthropic</a>.<a href="https://pkg.go.dev/github.com/anthropics/anthropic-sdk-go/v2#BetaComputerCursorPositionConfigParam">BetaComputerCursorPositionConfigParam</a>
- <a href="https://pkg.go.dev/github.com/anthropics/anthropic-sdk-go/v2">anthropic</a>.<a href="https://pkg.go.dev/github.com/anthropics/anthropic-sdk-go/v2#BetaComputerDoubleClickConfigParam">BetaComputerDoubleClickConfigParam</a>
- <a href="https://pkg.go.dev/github.com/anthropics/anthropic-sdk-go/v2">anthropic</a>.<a href="https://pkg.go.dev/github.com/anthropics/anthropic-sdk-go/v2#BetaComputerHoldKeyConfigParam">BetaComputerHoldKeyConfigParam</a>
- <a href="https://pkg.go.dev/github.com/anthropics/anthropic-sdk-go/v2">anthropic</a>.<a href="https://pkg.go.dev/github.com/anthropics/anthropic-sdk-go/v2#BetaComputerKeyConfigParam">BetaComputerKeyConfigParam</a>
- <a href="https://pkg.go.dev/github.com/anthropics/anthropic-sdk-go/v2">anthropic</a>.<a href="https://pkg.go.dev/github.com/anthropics/anthropic-sdk-go/v2#BetaComputerLeftClickConfigParam">BetaComputerLeftClickConfigParam</a>
- <a href="https://pkg.go.dev/github.com/anthropics/anthropic-sdk-go/v2">anthropic</a>.<a href="https://pkg.go.dev/github.com/anthropics/anthropic-sdk-go/v2#BetaComputerLeftClickDragConfigParam">BetaComputerLeftClickDragConfigParam</a>
- <a href="https://pkg.go.dev/github.com/anthropics/anthropic-sdk-go/v2">anthropic</a>.<a href="https://pkg.go.dev/github.com/anthropics/anthropic-sdk-go/v2#BetaComputerLeftMouseDownConfigParam">BetaComputerLeftMouseDownConfigParam</a>
- <a href="https://pkg.go.dev/github.com/anthropics/anthropic-sdk-go/v2">anthropic</a>.<a href="https://pkg.go.dev/github.com/anthropics/anthropic-sdk-go/v2#BetaComputerLeftMouseUpConfigParam">BetaComputerLeftMouseUpConfigParam</a>
- <a href="https://pkg.go.dev/github.com/anthropics/anthropic-sdk-go/v2">anthropic</a>.<a href="https://pkg.go.dev/github.com/anthropics/anthropic-sdk-go/v2#BetaComputerMiddleClickConfigParam">BetaComputerMiddleClickConfigParam</a>
- <a href="https://pkg.go.dev/github.com/anthropics/anthropic-sdk-go/v2">anthropic</a>.<a href="https://pkg.go.dev/github.com/anthropics/anthropic-sdk-go/v2#BetaComputerMouseMoveConfigParam">BetaComputerMouseMoveConfigParam</a>
- <a href="https://pkg.go.dev/github.com/anthropics/anthropic-sdk-go/v2">anthropic</a>.<a href="https://pkg.go.dev/github.com/anthropics/anthropic-sdk-go/v2#BetaComputerRightClickConfigParam">BetaComputerRightClickConfigParam</a>
- <a href="https://pkg.go.dev/github.com/anthropics/anthropic-sdk-go/v2">anthropic</a>.<a href="https://pkg.go.dev/github.com/anthropics/anthropic-sdk-go/v2#BetaComputerScreenshotConfigParam">BetaComputerScreenshotConfigParam</a>
- <a href="https://pkg.go.dev/github.com/anthropics/anthropic-sdk-go/v2">anthropic</a>.<a href="https://pkg.go.dev/github.com/anthropics/anthropic-sdk-go/v2#BetaComputerScrollConfigParam">BetaComputerScrollConfigParam</a>
- <a href="https://pkg.go.dev/github.com/anthropics/anthropic-sdk-go/v2">anthropic</a>.<a href="https://pkg.go.dev/github.com/anthropics/anthropic-sdk-go/v2#BetaComputerToolset20260801Param">BetaComputerToolset20260801Param</a>
- <a href="https://pkg.go.dev/github.com/anthropics/anthropic-sdk-go/v2">anthropic</a>.<a href="https://pkg.go.dev/github.com/anthropics/anthropic-sdk-go/v2#BetaComputerToolsetConfigsParam">BetaComputerToolsetConfigsParam</a>
- <a href="https://pkg.go.dev/github.com/anthropics/anthropic-sdk-go/v2">anthropic</a>.<a href="https://pkg.go.dev/github.com/anthropics/anthropic-sdk-go/v2#BetaComputerTripleClickConfigParam">BetaComputerTripleClickConfigParam</a>
- <a href="https://pkg.go.dev/github.com/anthropics/anthropic-sdk-go/v2">anthropic</a>.<a href="https://pkg.go.dev/github.com/anthropics/anthropic-sdk-go/v2#BetaComputerTypeConfigParam">BetaComputerTypeConfigParam</a>
- <a href="https://pkg.go.dev/github.com/anthropics/anthropic-sdk-go/v2">anthropic</a>.<a href="https://pkg.go.dev/github.com/anthropics/anthropic-sdk-go/v2#BetaComputerWaitConfigParam">BetaComputerWaitConfigParam</a>
- <a href="https://pkg.go.dev/github.com/anthropics/anthropic-sdk-go/v2">anthropic</a>.<a href="https://pkg.go.dev/github.com/anthropics/anthropic-sdk-go/v2#BetaComputerZoomConfigParam">BetaComputerZoomConfigParam</a>
- <a href="https://pkg.go.dev/github.com/anthropics/anthropic-sdk-go/v2">anthropic</a>.<a href="https://pkg.go.dev/github.com/anthropics/anthropic-sdk-go/v2#BetaContainerParams">BetaContainerParams</a>
- <a href="https://pkg.go.dev/github.com/anthropics/anthropic-sdk-go/v2">anthropic</a>.<a href="https://pkg.go.dev/github.com/anthropics/anthropic-sdk-go/v2#BetaContainerUploadBlockParam">BetaContainerUploadBlockParam</a>
- <a href="https://pkg.go.dev/github.com/anthropics/anthropic-sdk-go/v2">anthropic</a>.<a href="https://pkg.go.dev/github.com/anthropics/anthropic-sdk-go/v2#BetaContentBlockParamUnion">BetaContentBlockParamUnion</a>
- <a href="https://pkg.go.dev/github.com/anthropics/anthropic-sdk-go/v2">anthropic</a>.<a href="https://pkg.go.dev/github.com/anthropics/anthropic-sdk-go/v2#BetaContentBlockSourceParam">BetaContentBlockSourceParam</a>
- <a href="https://pkg.go.dev/github.com/anthropics/anthropic-sdk-go/v2">anthropic</a>.<a href="https://pkg.go.dev/github.com/anthropics/anthropic-sdk-go/v2#BetaContentBlockSourceContentUnionParam">BetaContentBlockSourceContentUnionParam</a>
- <a href="https://pkg.go.dev/github.com/anthropics/anthropic-sdk-go/v2">anthropic</a>.<a href="https://pkg.go.dev/github.com/anthropics/anthropic-sdk-go/v2#BetaContextManagementConfigParam">BetaContextManagementConfigParam</a>
- <a href="https://pkg.go.dev/github.com/anthropics/anthropic-sdk-go/v2">anthropic</a>.<a href="https://pkg.go.dev/github.com/anthropics/anthropic-sdk-go/v2#BetaDiagnosticsParam">BetaDiagnosticsParam</a>
- <a href="https://pkg.go.dev/github.com/anthropics/anthropic-sdk-go/v2">anthropic</a>.<a href="https://pkg.go.dev/github.com/anthropics/anthropic-sdk-go/v2#BetaDirectCallerParam">BetaDirectCallerParam</a>
- <a href="https://pkg.go.dev/github.com/anthropics/anthropic-sdk-go/v2">anthropic</a>.<a href="https://pkg.go.dev/github.com/anthropics/anthropic-sdk-go/v2#BetaEncryptedCodeExecutionResultBlockParam">BetaEncryptedCodeExecutionResultBlockParam</a>
- <a href="https://pkg.go.dev/github.com/anthropics/anthropic-sdk-go/v2">anthropic</a>.<a href="https://pkg.go.dev/github.com/anthropics/anthropic-sdk-go/v2#BetaFallbackBlockParam">BetaFallbackBlockParam</a>
- <a href="https://pkg.go.dev/github.com/anthropics/anthropic-sdk-go/v2">anthropic</a>.<a href="https://pkg.go.dev/github.com/anthropics/anthropic-sdk-go/v2#BetaFallbackCreditTokenParam">BetaFallbackCreditTokenParam</a>
- <a href="https://pkg.go.dev/github.com/anthropics/anthropic-sdk-go/v2">anthropic</a>.<a href="https://pkg.go.dev/github.com/anthropics/anthropic-sdk-go/v2#BetaFallbackInfoParam">BetaFallbackInfoParam</a>
- <a href="https://pkg.go.dev/github.com/anthropics/anthropic-sdk-go/v2">anthropic</a>.<a href="https://pkg.go.dev/github.com/anthropics/anthropic-sdk-go/v2#BetaFallbackParam">BetaFallbackParam</a>
- <a href="https://pkg.go.dev/github.com/anthropics/anthropic-sdk-go/v2">anthropic</a>.<a href="https://pkg.go.dev/github.com/anthropics/anthropic-sdk-go/v2#BetaFallbacksParamUnion">BetaFallbacksParamUnion</a>
- <a href="https://pkg.go.dev/github.com/anthropics/anthropic-sdk-go/v2">anthropic</a>.<a href="https://pkg.go.dev/github.com/anthropics/anthropic-sdk-go/v2#BetaFileDocumentSourceParam">BetaFileDocumentSourceParam</a>
- <a href="https://pkg.go.dev/github.com/anthropics/anthropic-sdk-go/v2">anthropic</a>.<a href="https://pkg.go.dev/github.com/anthropics/anthropic-sdk-go/v2#BetaFileImageSourceParam">BetaFileImageSourceParam</a>
- <a href="https://pkg.go.dev/github.com/anthropics/anthropic-sdk-go/v2">anthropic</a>.<a href="https://pkg.go.dev/github.com/anthropics/anthropic-sdk-go/v2#BetaImageBlockParam">BetaImageBlockParam</a>
- <a href="https://pkg.go.dev/github.com/anthropics/anthropic-sdk-go/v2">anthropic</a>.<a href="https://pkg.go.dev/github.com/anthropics/anthropic-sdk-go/v2#BetaImageTransformationsParam">BetaImageTransformationsParam</a>
- <a href="https://pkg.go.dev/github.com/anthropics/anthropic-sdk-go/v2">anthropic</a>.<a href="https://pkg.go.dev/github.com/anthropics/anthropic-sdk-go/v2#BetaInputTokensClearAtLeastParam">BetaInputTokensClearAtLeastParam</a>
- <a href="https://pkg.go.dev/github.com/anthropics/anthropic-sdk-go/v2">anthropic</a>.<a href="https://pkg.go.dev/github.com/anthropics/anthropic-sdk-go/v2#BetaInputTokensTriggerParam">BetaInputTokensTriggerParam</a>
- <a href="https://pkg.go.dev/github.com/anthropics/anthropic-sdk-go/v2">anthropic</a>.<a href="https://pkg.go.dev/github.com/anthropics/anthropic-sdk-go/v2#BetaJSONOutputFormatParam">BetaJSONOutputFormatParam</a>
- <a href="https://pkg.go.dev/github.com/anthropics/anthropic-sdk-go/v2">anthropic</a>.<a href="https://pkg.go.dev/github.com/anthropics/anthropic-sdk-go/v2#BetaMCPToolConfigParam">BetaMCPToolConfigParam</a>
- <a href="https://pkg.go.dev/github.com/anthropics/anthropic-sdk-go/v2">anthropic</a>.<a href="https://pkg.go.dev/github.com/anthropics/anthropic-sdk-go/v2#BetaMCPToolDefaultConfigParam">BetaMCPToolDefaultConfigParam</a>
- <a href="https://pkg.go.dev/github.com/anthropics/anthropic-sdk-go/v2">anthropic</a>.<a href="https://pkg.go.dev/github.com/anthropics/anthropic-sdk-go/v2#BetaMCPToolListingBlockParam">BetaMCPToolListingBlockParam</a>
- <a href="https://pkg.go.dev/github.com/anthropics/anthropic-sdk-go/v2">anthropic</a>.<a href="https://pkg.go.dev/github.com/anthropics/anthropic-sdk-go/v2#BetaMCPToolParam">BetaMCPToolParam</a>
- <a href="https://pkg.go.dev/github.com/anthropics/anthropic-sdk-go/v2">anthropic</a>.<a href="https://pkg.go.dev/github.com/anthropics/anthropic-sdk-go/v2#BetaMCPToolResultContentParamUnion">BetaMCPToolResultContentParamUnion</a>
- <a href="https://pkg.go.dev/github.com/anthropics/anthropic-sdk-go/v2">anthropic</a>.<a href="https://pkg.go.dev/github.com/anthropics/anthropic-sdk-go/v2#BetaMCPToolResultImageBlockParam">BetaMCPToolResultImageBlockParam</a>
- <a href="https://pkg.go.dev/github.com/anthropics/anthropic-sdk-go/v2">anthropic</a>.<a href="https://pkg.go.dev/github.com/anthropics/anthropic-sdk-go/v2#BetaMCPToolUseBlockParam">BetaMCPToolUseBlockParam</a>
- <a href="https://pkg.go.dev/github.com/anthropics/anthropic-sdk-go/v2">anthropic</a>.<a href="https://pkg.go.dev/github.com/anthropics/anthropic-sdk-go/v2#BetaMCPToolsetParam">BetaMCPToolsetParam</a>
- <a href="https://pkg.go.dev/github.com/anthropics/anthropic-sdk-go/v2">anthropic</a>.<a href="https://pkg.go.dev/github.com/anthropics/anthropic-sdk-go/v2#BetaMemoryTool20250818Param">BetaMemoryTool20250818Param</a>
- <a href="https://pkg.go.dev/github.com/anthropics/anthropic-sdk-go/v2">anthropic</a>.<a href="https://pkg.go.dev/github.com/anthropics/anthropic-sdk-go/v2#[]BetaContentBlockParamUnion">[]BetaContentBlockParamUnion</a>
- <a href="https://pkg.go.dev/github.com/anthropics/anthropic-sdk-go/v2">anthropic</a>.<a href="https://pkg.go.dev/github.com/anthropics/anthropic-sdk-go/v2#BetaMessageParam">BetaMessageParam</a>
- <a href="https://pkg.go.dev/github.com/anthropics/anthropic-sdk-go/v2">anthropic</a>.<a href="https://pkg.go.dev/github.com/anthropics/anthropic-sdk-go/v2#BetaMessageThreadParamUnion">BetaMessageThreadParamUnion</a>
- <a href="https://pkg.go.dev/github.com/anthropics/anthropic-sdk-go/v2">anthropic</a>.<a href="https://pkg.go.dev/github.com/anthropics/anthropic-sdk-go/v2#BetaMetadataParam">BetaMetadataParam</a>
- <a href="https://pkg.go.dev/github.com/anthropics/anthropic-sdk-go/v2">anthropic</a>.<a href="https://pkg.go.dev/github.com/anthropics/anthropic-sdk-go/v2#BetaOutputConfigParam">BetaOutputConfigParam</a>
- <a href="https://pkg.go.dev/github.com/anthropics/anthropic-sdk-go/v2">anthropic</a>.<a href="https://pkg.go.dev/github.com/anthropics/anthropic-sdk-go/v2#BetaPlainTextSourceParam">BetaPlainTextSourceParam</a>
- <a href="https://pkg.go.dev/github.com/anthropics/anthropic-sdk-go/v2">anthropic</a>.<a href="https://pkg.go.dev/github.com/anthropics/anthropic-sdk-go/v2#BetaRedactedThinkingBlockParam">BetaRedactedThinkingBlockParam</a>
- <a href="https://pkg.go.dev/github.com/anthropics/anthropic-sdk-go/v2">anthropic</a>.<a href="https://pkg.go.dev/github.com/anthropics/anthropic-sdk-go/v2#BetaRequestDocumentBlockParam">BetaRequestDocumentBlockParam</a>
- <a href="https://pkg.go.dev/github.com/anthropics/anthropic-sdk-go/v2">anthropic</a>.<a href="https://pkg.go.dev/github.com/anthropics/anthropic-sdk-go/v2#BetaRequestMCPServerToolConfigurationParam">BetaRequestMCPServerToolConfigurationParam</a>
- <a href="https://pkg.go.dev/github.com/anthropics/anthropic-sdk-go/v2">anthropic</a>.<a href="https://pkg.go.dev/github.com/anthropics/anthropic-sdk-go/v2#BetaRequestMCPServerURLDefinitionParam">BetaRequestMCPServerURLDefinitionParam</a>
- <a href="https://pkg.go.dev/github.com/anthropics/anthropic-sdk-go/v2">anthropic</a>.<a href="https://pkg.go.dev/github.com/anthropics/anthropic-sdk-go/v2#BetaRequestMCPToolResultBlockParam">BetaRequestMCPToolResultBlockParam</a>
- <a href="https://pkg.go.dev/github.com/anthropics/anthropic-sdk-go/v2">anthropic</a>.<a href="https://pkg.go.dev/github.com/anthropics/anthropic-sdk-go/v2#BetaRequestToolAdditionBlockParam">BetaRequestToolAdditionBlockParam</a>
- <a href="https://pkg.go.dev/github.com/anthropics/anthropic-sdk-go/v2">anthropic</a>.<a href="https://pkg.go.dev/github.com/anthropics/anthropic-sdk-go/v2#BetaRequestToolRemovalBlockParam">BetaRequestToolRemovalBlockParam</a>
- <a href="https://pkg.go.dev/github.com/anthropics/anthropic-sdk-go/v2">anthropic</a>.<a href="https://pkg.go.dev/github.com/anthropics/anthropic-sdk-go/v2#BetaResumptionDisabledParam">BetaResumptionDisabledParam</a>
- <a href="https://pkg.go.dev/github.com/anthropics/anthropic-sdk-go/v2">anthropic</a>.<a href="https://pkg.go.dev/github.com/anthropics/anthropic-sdk-go/v2#BetaResumptionEnabledParam">BetaResumptionEnabledParam</a>
- <a href="https://pkg.go.dev/github.com/anthropics/anthropic-sdk-go/v2">anthropic</a>.<a href="https://pkg.go.dev/github.com/anthropics/anthropic-sdk-go/v2#BetaResumptionParamUnion">BetaResumptionParamUnion</a>
- <a href="https://pkg.go.dev/github.com/anthropics/anthropic-sdk-go/v2">anthropic</a>.<a href="https://pkg.go.dev/github.com/anthropics/anthropic-sdk-go/v2#BetaSearchResultBlockParam">BetaSearchResultBlockParam</a>
- <a href="https://pkg.go.dev/github.com/anthropics/anthropic-sdk-go/v2">anthropic</a>.<a href="https://pkg.go.dev/github.com/anthropics/anthropic-sdk-go/v2#BetaServerToolCallerParam">BetaServerToolCallerParam</a>
- <a href="https://pkg.go.dev/github.com/anthropics/anthropic-sdk-go/v2">anthropic</a>.<a href="https://pkg.go.dev/github.com/anthropics/anthropic-sdk-go/v2#BetaServerToolCaller20260120Param">BetaServerToolCaller20260120Param</a>
- <a href="https://pkg.go.dev/github.com/anthropics/anthropic-sdk-go/v2">anthropic</a>.<a href="https://pkg.go.dev/github.com/anthropics/anthropic-sdk-go/v2#BetaServerToolUseBlockParam">BetaServerToolUseBlockParam</a>
- <a href="https://pkg.go.dev/github.com/anthropics/anthropic-sdk-go/v2">anthropic</a>.<a href="https://pkg.go.dev/github.com/anthropics/anthropic-sdk-go/v2#BetaSkillParams">BetaSkillParams</a>
- <a href="https://pkg.go.dev/github.com/anthropics/anthropic-sdk-go/v2">anthropic</a>.<a href="https://pkg.go.dev/github.com/anthropics/anthropic-sdk-go/v2#BetaSummarizeCompactionParam">BetaSummarizeCompactionParam</a>
- <a href="https://pkg.go.dev/github.com/anthropics/anthropic-sdk-go/v2">anthropic</a>.<a href="https://pkg.go.dev/github.com/anthropics/anthropic-sdk-go/v2#BetaSystemMessageOutputConfigParam">BetaSystemMessageOutputConfigParam</a>
- <a href="https://pkg.go.dev/github.com/anthropics/anthropic-sdk-go/v2">anthropic</a>.<a href="https://pkg.go.dev/github.com/anthropics/anthropic-sdk-go/v2#BetaSystemMessageParam">BetaSystemMessageParam</a>
- <a href="https://pkg.go.dev/github.com/anthropics/anthropic-sdk-go/v2">anthropic</a>.<a href="https://pkg.go.dev/github.com/anthropics/anthropic-sdk-go/v2#BetaTextBlockParam">BetaTextBlockParam</a>
- <a href="https://pkg.go.dev/github.com/anthropics/anthropic-sdk-go/v2">anthropic</a>.<a href="https://pkg.go.dev/github.com/anthropics/anthropic-sdk-go/v2#BetaTextCitationParamUnion">BetaTextCitationParamUnion</a>
- <a href="https://pkg.go.dev/github.com/anthropics/anthropic-sdk-go/v2">anthropic</a>.<a href="https://pkg.go.dev/github.com/anthropics/anthropic-sdk-go/v2#BetaTextEditorCodeExecutionCreateResultBlockParam">BetaTextEditorCodeExecutionCreateResultBlockParam</a>
- <a href="https://pkg.go.dev/github.com/anthropics/anthropic-sdk-go/v2">anthropic</a>.<a href="https://pkg.go.dev/github.com/anthropics/anthropic-sdk-go/v2#BetaTextEditorCodeExecutionStrReplaceResultBlockParam">BetaTextEditorCodeExecutionStrReplaceResultBlockParam</a>
- <a href="https://pkg.go.dev/github.com/anthropics/anthropic-sdk-go/v2">anthropic</a>.<a href="https://pkg.go.dev/github.com/anthropics/anthropic-sdk-go/v2#BetaTextEditorCodeExecutionToolResultBlockParam">BetaTextEditorCodeExecutionToolResultBlockParam</a>
- <a href="https://pkg.go.dev/github.com/anthropics/anthropic-sdk-go/v2">anthropic</a>.<a href="https://pkg.go.dev/github.com/anthropics/anthropic-sdk-go/v2#BetaTextEditorCodeExecutionToolResultErrorParam">BetaTextEditorCodeExecutionToolResultErrorParam</a>
- <a href="https://pkg.go.dev/github.com/anthropics/anthropic-sdk-go/v2">anthropic</a>.<a href="https://pkg.go.dev/github.com/anthropics/anthropic-sdk-go/v2#BetaTextEditorCodeExecutionViewResultBlockParam">BetaTextEditorCodeExecutionViewResultBlockParam</a>
- <a href="https://pkg.go.dev/github.com/anthropics/anthropic-sdk-go/v2">anthropic</a>.<a href="https://pkg.go.dev/github.com/anthropics/anthropic-sdk-go/v2#BetaThinkingBlockBindingParam">BetaThinkingBlockBindingParam</a>
- <a href="https://pkg.go.dev/github.com/anthropics/anthropic-sdk-go/v2">anthropic</a>.<a href="https://pkg.go.dev/github.com/anthropics/anthropic-sdk-go/v2#BetaThinkingBlockParam">BetaThinkingBlockParam</a>
- <a href="https://pkg.go.dev/github.com/anthropics/anthropic-sdk-go/v2">anthropic</a>.<a href="https://pkg.go.dev/github.com/anthropics/anthropic-sdk-go/v2#BetaThinkingConfigAdaptiveParam">BetaThinkingConfigAdaptiveParam</a>
- <a href="https://pkg.go.dev/github.com/anthropics/anthropic-sdk-go/v2">anthropic</a>.<a href="https://pkg.go.dev/github.com/anthropics/anthropic-sdk-go/v2#BetaThinkingConfigBetweenToolsParam">BetaThinkingConfigBetweenToolsParam</a>
- <a href="https://pkg.go.dev/github.com/anthropics/anthropic-sdk-go/v2">anthropic</a>.<a href="https://pkg.go.dev/github.com/anthropics/anthropic-sdk-go/v2#BetaThinkingConfigDisabledParam">BetaThinkingConfigDisabledParam</a>
- <a href="https://pkg.go.dev/github.com/anthropics/anthropic-sdk-go/v2">anthropic</a>.<a href="https://pkg.go.dev/github.com/anthropics/anthropic-sdk-go/v2#BetaThinkingConfigEnabledParam">BetaThinkingConfigEnabledParam</a>
- <a href="https://pkg.go.dev/github.com/anthropics/anthropic-sdk-go/v2">anthropic</a>.<a href="https://pkg.go.dev/github.com/anthropics/anthropic-sdk-go/v2#BetaThinkingConfigParamUnion">BetaThinkingConfigParamUnion</a>
- <a href="https://pkg.go.dev/github.com/anthropics/anthropic-sdk-go/v2">anthropic</a>.<a href="https://pkg.go.dev/github.com/anthropics/anthropic-sdk-go/v2#BetaThinkingPrefixMismatchBehavior">BetaThinkingPrefixMismatchBehavior</a>
- <a href="https://pkg.go.dev/github.com/anthropics/anthropic-sdk-go/v2">anthropic</a>.<a href="https://pkg.go.dev/github.com/anthropics/anthropic-sdk-go/v2#BetaThinkingTurnsParam">BetaThinkingTurnsParam</a>
- <a href="https://pkg.go.dev/github.com/anthropics/anthropic-sdk-go/v2">anthropic</a>.<a href="https://pkg.go.dev/github.com/anthropics/anthropic-sdk-go/v2#BetaThreadContinueParams">BetaThreadContinueParams</a>
- <a href="https://pkg.go.dev/github.com/anthropics/anthropic-sdk-go/v2">anthropic</a>.<a href="https://pkg.go.dev/github.com/anthropics/anthropic-sdk-go/v2#BetaThreadCreateParams">BetaThreadCreateParams</a>
- <a href="https://pkg.go.dev/github.com/anthropics/anthropic-sdk-go/v2">anthropic</a>.<a href="https://pkg.go.dev/github.com/anthropics/anthropic-sdk-go/v2#BetaTokenTaskBudgetParam">BetaTokenTaskBudgetParam</a>
- <a href="https://pkg.go.dev/github.com/anthropics/anthropic-sdk-go/v2">anthropic</a>.<a href="https://pkg.go.dev/github.com/anthropics/anthropic-sdk-go/v2#BetaToolParam">BetaToolParam</a>
- <a href="https://pkg.go.dev/github.com/anthropics/anthropic-sdk-go/v2">anthropic</a>.<a href="https://pkg.go.dev/github.com/anthropics/anthropic-sdk-go/v2#BetaToolBash20241022Param">BetaToolBash20241022Param</a>
- <a href="https://pkg.go.dev/github.com/anthropics/anthropic-sdk-go/v2">anthropic</a>.<a href="https://pkg.go.dev/github.com/anthropics/anthropic-sdk-go/v2#BetaToolBash20250124Param">BetaToolBash20250124Param</a>
- <a href="https://pkg.go.dev/github.com/anthropics/anthropic-sdk-go/v2">anthropic</a>.<a href="https://pkg.go.dev/github.com/anthropics/anthropic-sdk-go/v2#BetaToolChangeMCPToolReferenceParam">BetaToolChangeMCPToolReferenceParam</a>
- <a href="https://pkg.go.dev/github.com/anthropics/anthropic-sdk-go/v2">anthropic</a>.<a href="https://pkg.go.dev/github.com/anthropics/anthropic-sdk-go/v2#BetaToolChangeMCPToolsetReferenceParam">BetaToolChangeMCPToolsetReferenceParam</a>
- <a href="https://pkg.go.dev/github.com/anthropics/anthropic-sdk-go/v2">anthropic</a>.<a href="https://pkg.go.dev/github.com/anthropics/anthropic-sdk-go/v2#BetaToolChangeToolDefinitionParam">BetaToolChangeToolDefinitionParam</a>
- <a href="https://pkg.go.dev/github.com/anthropics/anthropic-sdk-go/v2">anthropic</a>.<a href="https://pkg.go.dev/github.com/anthropics/anthropic-sdk-go/v2#BetaToolChangeToolReferenceParam">BetaToolChangeToolReferenceParam</a>
- <a href="https://pkg.go.dev/github.com/anthropics/anthropic-sdk-go/v2">anthropic</a>.<a href="https://pkg.go.dev/github.com/anthropics/anthropic-sdk-go/v2#BetaToolChoiceUnionParam">BetaToolChoiceUnionParam</a>
- <a href="https://pkg.go.dev/github.com/anthropics/anthropic-sdk-go/v2">anthropic</a>.<a href="https://pkg.go.dev/github.com/anthropics/anthropic-sdk-go/v2#BetaToolChoiceAnyParam">BetaToolChoiceAnyParam</a>
- <a href="https://pkg.go.dev/github.com/anthropics/anthropic-sdk-go/v2">anthropic</a>.<a href="https://pkg.go.dev/github.com/anthropics/anthropic-sdk-go/v2#BetaToolChoiceAutoParam">BetaToolChoiceAutoParam</a>
- <a href="https://pkg.go.dev/github.com/anthropics/anthropic-sdk-go/v2">anthropic</a>.<a href="https://pkg.go.dev/github.com/anthropics/anthropic-sdk-go/v2#BetaToolChoiceNoneParam">BetaToolChoiceNoneParam</a>
- <a href="https://pkg.go.dev/github.com/anthropics/anthropic-sdk-go/v2">anthropic</a>.<a href="https://pkg.go.dev/github.com/anthropics/anthropic-sdk-go/v2#BetaToolChoiceToolParam">BetaToolChoiceToolParam</a>
- <a href="https://pkg.go.dev/github.com/anthropics/anthropic-sdk-go/v2">anthropic</a>.<a href="https://pkg.go.dev/github.com/anthropics/anthropic-sdk-go/v2#BetaToolComputerUse20241022Param">BetaToolComputerUse20241022Param</a>
- <a href="https://pkg.go.dev/github.com/anthropics/anthropic-sdk-go/v2">anthropic</a>.<a href="https://pkg.go.dev/github.com/anthropics/anthropic-sdk-go/v2#BetaToolComputerUse20250124Param">BetaToolComputerUse20250124Param</a>
- <a href="https://pkg.go.dev/github.com/anthropics/anthropic-sdk-go/v2">anthropic</a>.<a href="https://pkg.go.dev/github.com/anthropics/anthropic-sdk-go/v2#BetaToolComputerUse20251124Param">BetaToolComputerUse20251124Param</a>
- <a href="https://pkg.go.dev/github.com/anthropics/anthropic-sdk-go/v2">anthropic</a>.<a href="https://pkg.go.dev/github.com/anthropics/anthropic-sdk-go/v2#BetaToolReferenceBlockParam">BetaToolReferenceBlockParam</a>
- <a href="https://pkg.go.dev/github.com/anthropics/anthropic-sdk-go/v2">anthropic</a>.<a href="https://pkg.go.dev/github.com/anthropics/anthropic-sdk-go/v2#BetaToolResultBlockParam">BetaToolResultBlockParam</a>
- <a href="https://pkg.go.dev/github.com/anthropics/anthropic-sdk-go/v2">anthropic</a>.<a href="https://pkg.go.dev/github.com/anthropics/anthropic-sdk-go/v2#BetaToolSearchToolBm25_20251119Param">BetaToolSearchToolBm25_20251119Param</a>
- <a href="https://pkg.go.dev/github.com/anthropics/anthropic-sdk-go/v2">anthropic</a>.<a href="https://pkg.go.dev/github.com/anthropics/anthropic-sdk-go/v2#BetaToolSearchToolRegex20251119Param">BetaToolSearchToolRegex20251119Param</a>
- <a href="https://pkg.go.dev/github.com/anthropics/anthropic-sdk-go/v2">anthropic</a>.<a href="https://pkg.go.dev/github.com/anthropics/anthropic-sdk-go/v2#BetaToolSearchToolResultBlockParam">BetaToolSearchToolResultBlockParam</a>
- <a href="https://pkg.go.dev/github.com/anthropics/anthropic-sdk-go/v2">anthropic</a>.<a href="https://pkg.go.dev/github.com/anthropics/anthropic-sdk-go/v2#BetaToolSearchToolResultErrorParam">BetaToolSearchToolResultErrorParam</a>
- <a href="https://pkg.go.dev/github.com/anthropics/anthropic-sdk-go/v2">anthropic</a>.<a href="https://pkg.go.dev/github.com/anthropics/anthropic-sdk-go/v2#BetaToolSearchToolSearchResultBlockParam">BetaToolSearchToolSearchResultBlockParam</a>
- <a href="https://pkg.go.dev/github.com/anthropics/anthropic-sdk-go/v2">anthropic</a>.<a href="https://pkg.go.dev/github.com/anthropics/anthropic-sdk-go/v2#BetaToolTextEditor20241022Param">BetaToolTextEditor20241022Param</a>
- <a href="https://pkg.go.dev/github.com/anthropics/anthropic-sdk-go/v2">anthropic</a>.<a href="https://pkg.go.dev/github.com/anthropics/anthropic-sdk-go/v2#BetaToolTextEditor20250124Param">BetaToolTextEditor20250124Param</a>
- <a href="https://pkg.go.dev/github.com/anthropics/anthropic-sdk-go/v2">anthropic</a>.<a href="https://pkg.go.dev/github.com/anthropics/anthropic-sdk-go/v2#BetaToolTextEditor20250429Param">BetaToolTextEditor20250429Param</a>
- <a href="https://pkg.go.dev/github.com/anthropics/anthropic-sdk-go/v2">anthropic</a>.<a href="https://pkg.go.dev/github.com/anthropics/anthropic-sdk-go/v2#BetaToolTextEditor20250728Param">BetaToolTextEditor20250728Param</a>
- <a href="https://pkg.go.dev/github.com/anthropics/anthropic-sdk-go/v2">anthropic</a>.<a href="https://pkg.go.dev/github.com/anthropics/anthropic-sdk-go/v2#BetaToolUnionParam">BetaToolUnionParam</a>
- <a href="https://pkg.go.dev/github.com/anthropics/anthropic-sdk-go/v2">anthropic</a>.<a href="https://pkg.go.dev/github.com/anthropics/anthropic-sdk-go/v2#BetaToolUseBlockParam">BetaToolUseBlockParam</a>
- <a href="https://pkg.go.dev/github.com/anthropics/anthropic-sdk-go/v2">anthropic</a>.<a href="https://pkg.go.dev/github.com/anthropics/anthropic-sdk-go/v2#BetaToolUsesKeepParam">BetaToolUsesKeepParam</a>
- <a href="https://pkg.go.dev/github.com/anthropics/anthropic-sdk-go/v2">anthropic</a>.<a href="https://pkg.go.dev/github.com/anthropics/anthropic-sdk-go/v2#BetaToolUsesTriggerParam">BetaToolUsesTriggerParam</a>
- <a href="https://pkg.go.dev/github.com/anthropics/anthropic-sdk-go/v2">anthropic</a>.<a href="https://pkg.go.dev/github.com/anthropics/anthropic-sdk-go/v2#BetaURLImageSourceParam">BetaURLImageSourceParam</a>
- <a href="https://pkg.go.dev/github.com/anthropics/anthropic-sdk-go/v2">anthropic</a>.<a href="https://pkg.go.dev/github.com/anthropics/anthropic-sdk-go/v2#BetaURLPDFSourceParam">BetaURLPDFSourceParam</a>
- <a href="https://pkg.go.dev/github.com/anthropics/anthropic-sdk-go/v2">anthropic</a>.<a href="https://pkg.go.dev/github.com/anthropics/anthropic-sdk-go/v2#BetaUserLocationParam">BetaUserLocationParam</a>
- <a href="https://pkg.go.dev/github.com/anthropics/anthropic-sdk-go/v2">anthropic</a>.<a href="https://pkg.go.dev/github.com/anthropics/anthropic-sdk-go/v2#BetaUserMessageParam">BetaUserMessageParam</a>
- <a href="https://pkg.go.dev/github.com/anthropics/anthropic-sdk-go/v2">anthropic</a>.<a href="https://pkg.go.dev/github.com/anthropics/anthropic-sdk-go/v2#BetaWaitTool20261101Param">BetaWaitTool20261101Param</a>
- <a href="https://pkg.go.dev/github.com/anthropics/anthropic-sdk-go/v2">anthropic</a>.<a href="https://pkg.go.dev/github.com/anthropics/anthropic-sdk-go/v2#BetaWebFetchBlockParam">BetaWebFetchBlockParam</a>
- <a href="https://pkg.go.dev/github.com/anthropics/anthropic-sdk-go/v2">anthropic</a>.<a href="https://pkg.go.dev/github.com/anthropics/anthropic-sdk-go/v2#BetaWebFetchTool20250910Param">BetaWebFetchTool20250910Param</a>
- <a href="https://pkg.go.dev/github.com/anthropics/anthropic-sdk-go/v2">anthropic</a>.<a href="https://pkg.go.dev/github.com/anthropics/anthropic-sdk-go/v2#BetaWebFetchTool20260209Param">BetaWebFetchTool20260209Param</a>
- <a href="https://pkg.go.dev/github.com/anthropics/anthropic-sdk-go/v2">anthropic</a>.<a href="https://pkg.go.dev/github.com/anthropics/anthropic-sdk-go/v2#BetaWebFetchTool20260309Param">BetaWebFetchTool20260309Param</a>
- <a href="https://pkg.go.dev/github.com/anthropics/anthropic-sdk-go/v2">anthropic</a>.<a href="https://pkg.go.dev/github.com/anthropics/anthropic-sdk-go/v2#BetaWebFetchTool20260318Param">BetaWebFetchTool20260318Param</a>
- <a href="https://pkg.go.dev/github.com/anthropics/anthropic-sdk-go/v2">anthropic</a>.<a href="https://pkg.go.dev/github.com/anthropics/anthropic-sdk-go/v2#BetaWebFetchToolResultBlockParam">BetaWebFetchToolResultBlockParam</a>
- <a href="https://pkg.go.dev/github.com/anthropics/anthropic-sdk-go/v2">anthropic</a>.<a href="https://pkg.go.dev/github.com/anthropics/anthropic-sdk-go/v2#BetaWebFetchToolResultErrorBlockParam">BetaWebFetchToolResultErrorBlockParam</a>
- <a href="https://pkg.go.dev/github.com/anthropics/anthropic-sdk-go/v2">anthropic</a>.<a href="https://pkg.go.dev/github.com/anthropics/anthropic-sdk-go/v2#BetaWebFetchToolResultErrorCode">BetaWebFetchToolResultErrorCode</a>
- <a href="https://pkg.go.dev/github.com/anthropics/anthropic-sdk-go/v2">anthropic</a>.<a href="https://pkg.go.dev/github.com/anthropics/anthropic-sdk-go/v2#BetaWebFetchURLSourceAllParam">BetaWebFetchURLSourceAllParam</a>
- <a href="https://pkg.go.dev/github.com/anthropics/anthropic-sdk-go/v2">anthropic</a>.<a href="https://pkg.go.dev/github.com/anthropics/anthropic-sdk-go/v2#BetaWebFetchURLSourceExceptParam">BetaWebFetchURLSourceExceptParam</a>
- <a href="https://pkg.go.dev/github.com/anthropics/anthropic-sdk-go/v2">anthropic</a>.<a href="https://pkg.go.dev/github.com/anthropics/anthropic-sdk-go/v2#BetaWebFetchURLSourceNoneParam">BetaWebFetchURLSourceNoneParam</a>
- <a href="https://pkg.go.dev/github.com/anthropics/anthropic-sdk-go/v2">anthropic</a>.<a href="https://pkg.go.dev/github.com/anthropics/anthropic-sdk-go/v2#BetaWebFetchURLSourceOnlyParam">BetaWebFetchURLSourceOnlyParam</a>
- <a href="https://pkg.go.dev/github.com/anthropics/anthropic-sdk-go/v2">anthropic</a>.<a href="https://pkg.go.dev/github.com/anthropics/anthropic-sdk-go/v2#BetaWebFetchURLSourceToolReferenceParam">BetaWebFetchURLSourceToolReferenceParam</a>
- <a href="https://pkg.go.dev/github.com/anthropics/anthropic-sdk-go/v2">anthropic</a>.<a href="https://pkg.go.dev/github.com/anthropics/anthropic-sdk-go/v2#BetaWebFetchURLSourcesParam">BetaWebFetchURLSourcesParam</a>
- <a href="https://pkg.go.dev/github.com/anthropics/anthropic-sdk-go/v2">anthropic</a>.<a href="https://pkg.go.dev/github.com/anthropics/anthropic-sdk-go/v2#BetaWebSearchResultBlockParam">BetaWebSearchResultBlockParam</a>
- <a href="https://pkg.go.dev/github.com/anthropics/anthropic-sdk-go/v2">anthropic</a>.<a href="https://pkg.go.dev/github.com/anthropics/anthropic-sdk-go/v2#BetaWebSearchTool20250305Param">BetaWebSearchTool20250305Param</a>
- <a href="https://pkg.go.dev/github.com/anthropics/anthropic-sdk-go/v2">anthropic</a>.<a href="https://pkg.go.dev/github.com/anthropics/anthropic-sdk-go/v2#BetaWebSearchTool20260209Param">BetaWebSearchTool20260209Param</a>
- <a href="https://pkg.go.dev/github.com/anthropics/anthropic-sdk-go/v2">anthropic</a>.<a href="https://pkg.go.dev/github.com/anthropics/anthropic-sdk-go/v2#BetaWebSearchTool20260318Param">BetaWebSearchTool20260318Param</a>
- <a href="https://pkg.go.dev/github.com/anthropics/anthropic-sdk-go/v2">anthropic</a>.<a href="https://pkg.go.dev/github.com/anthropics/anthropic-sdk-go/v2#BetaWebSearchToolRequestErrorObjectParam">BetaWebSearchToolRequestErrorObjectParam</a>
- <a href="https://pkg.go.dev/github.com/anthropics/anthropic-sdk-go/v2">anthropic</a>.<a href="https://pkg.go.dev/github.com/anthropics/anthropic-sdk-go/v2#BetaWebSearchToolResultBlockParam">BetaWebSearchToolResultBlockParam</a>
- <a href="https://pkg.go.dev/github.com/anthropics/anthropic-sdk-go/v2">anthropic</a>.<a href="https://pkg.go.dev/github.com/anthropics/anthropic-sdk-go/v2#BetaWebSearchToolResultBlockParamContentUnion">BetaWebSearchToolResultBlockParamContentUnion</a>
- <a href="https://pkg.go.dev/github.com/anthropics/anthropic-sdk-go/v2">anthropic</a>.<a href="https://pkg.go.dev/github.com/anthropics/anthropic-sdk-go/v2#BetaWebSearchToolResultErrorCode">BetaWebSearchToolResultErrorCode</a>

Response Types:

- <a href="https://pkg.go.dev/github.com/anthropics/anthropic-sdk-go/v2">anthropic</a>.<a href="https://pkg.go.dev/github.com/anthropics/anthropic-sdk-go/v2#BetaAdvisorMessageIterationUsage">BetaAdvisorMessageIterationUsage</a>
- <a href="https://pkg.go.dev/github.com/anthropics/anthropic-sdk-go/v2">anthropic</a>.<a href="https://pkg.go.dev/github.com/anthropics/anthropic-sdk-go/v2#BetaAdvisorRedactedResultBlock">BetaAdvisorRedactedResultBlock</a>
- <a href="https://pkg.go.dev/github.com/anthropics/anthropic-sdk-go/v2">anthropic</a>.<a href="https://pkg.go.dev/github.com/anthropics/anthropic-sdk-go/v2#BetaAdvisorResultBlock">BetaAdvisorResultBlock</a>
- <a href="https://pkg.go.dev/github.com/anthropics/anthropic-sdk-go/v2">anthropic</a>.<a href="https://pkg.go.dev/github.com/anthropics/anthropic-sdk-go/v2#BetaAdvisorTool20260301">BetaAdvisorTool20260301</a>
- <a href="https://pkg.go.dev/github.com/anthropics/anthropic-sdk-go/v2">anthropic</a>.<a href="https://pkg.go.dev/github.com/anthropics/anthropic-sdk-go/v2#BetaAdvisorToolResultBlock">BetaAdvisorToolResultBlock</a>
- <a href="https://pkg.go.dev/github.com/anthropics/anthropic-sdk-go/v2">anthropic</a>.<a href="https://pkg.go.dev/github.com/anthropics/anthropic-sdk-go/v2#BetaAdvisorToolResultErrorObject">BetaAdvisorToolResultErrorObject</a>
- <a href="https://pkg.go.dev/github.com/anthropics/anthropic-sdk-go/v2">anthropic</a>.<a href="https://pkg.go.dev/github.com/anthropics/anthropic-sdk-go/v2#BetaBase64ImageSource">BetaBase64ImageSource</a>
- <a href="https://pkg.go.dev/github.com/anthropics/anthropic-sdk-go/v2">anthropic</a>.<a href="https://pkg.go.dev/github.com/anthropics/anthropic-sdk-go/v2#BetaBase64PDFSource">BetaBase64PDFSource</a>
- <a href="https://pkg.go.dev/github.com/anthropics/anthropic-sdk-go/v2">anthropic</a>.<a href="https://pkg.go.dev/github.com/anthropics/anthropic-sdk-go/v2#BetaBashCodeExecutionOutputBlock">BetaBashCodeExecutionOutputBlock</a>
- <a href="https://pkg.go.dev/github.com/anthropics/anthropic-sdk-go/v2">anthropic</a>.<a href="https://pkg.go.dev/github.com/anthropics/anthropic-sdk-go/v2#BetaBashCodeExecutionResultBlock">BetaBashCodeExecutionResultBlock</a>
- <a href="https://pkg.go.dev/github.com/anthropics/anthropic-sdk-go/v2">anthropic</a>.<a href="https://pkg.go.dev/github.com/anthropics/anthropic-sdk-go/v2#BetaBashCodeExecutionToolResultBlock">BetaBashCodeExecutionToolResultBlock</a>
- <a href="https://pkg.go.dev/github.com/anthropics/anthropic-sdk-go/v2">anthropic</a>.<a href="https://pkg.go.dev/github.com/anthropics/anthropic-sdk-go/v2#BetaBashCodeExecutionToolResultErrorObject">BetaBashCodeExecutionToolResultErrorObject</a>
- <a href="https://pkg.go.dev/github.com/anthropics/anthropic-sdk-go/v2">anthropic</a>.<a href="https://pkg.go.dev/github.com/anthropics/anthropic-sdk-go/v2#BetaBrowserClickTargetUnion">BetaBrowserClickTargetUnion</a>
- <a href="https://pkg.go.dev/github.com/anthropics/anthropic-sdk-go/v2">anthropic</a>.<a href="https://pkg.go.dev/github.com/anthropics/anthropic-sdk-go/v2#BetaBrowserCloseTabConfig">BetaBrowserCloseTabConfig</a>
- <a href="https://pkg.go.dev/github.com/anthropics/anthropic-sdk-go/v2">anthropic</a>.<a href="https://pkg.go.dev/github.com/anthropics/anthropic-sdk-go/v2#BetaBrowserCloseTabInput">BetaBrowserCloseTabInput</a>
- <a href="https://pkg.go.dev/github.com/anthropics/anthropic-sdk-go/v2">anthropic</a>.<a href="https://pkg.go.dev/github.com/anthropics/anthropic-sdk-go/v2#BetaBrowserCloseTabToolUseBlock">BetaBrowserCloseTabToolUseBlock</a>
- <a href="https://pkg.go.dev/github.com/anthropics/anthropic-sdk-go/v2">anthropic</a>.<a href="https://pkg.go.dev/github.com/anthropics/anthropic-sdk-go/v2#BetaBrowserCoordinateTarget">BetaBrowserCoordinateTarget</a>
- <a href="https://pkg.go.dev/github.com/anthropics/anthropic-sdk-go/v2">anthropic</a>.<a href="https://pkg.go.dev/github.com/anthropics/anthropic-sdk-go/v2#BetaBrowserDoubleClickConfig">BetaBrowserDoubleClickConfig</a>
- <a href="https://pkg.go.dev/github.com/anthropics/anthropic-sdk-go/v2">anthropic</a>.<a href="https://pkg.go.dev/github.com/anthropics/anthropic-sdk-go/v2#BetaBrowserDoubleClickInput">BetaBrowserDoubleClickInput</a>
- <a href="https://pkg.go.dev/github.com/anthropics/anthropic-sdk-go/v2">anthropic</a>.<a href="https://pkg.go.dev/github.com/anthropics/anthropic-sdk-go/v2#BetaBrowserDoubleClickToolUseBlock">BetaBrowserDoubleClickToolUseBlock</a>
- <a href="https://pkg.go.dev/github.com/anthropics/anthropic-sdk-go/v2">anthropic</a>.<a href="https://pkg.go.dev/github.com/anthropics/anthropic-sdk-go/v2#BetaBrowserFileUploadConfig">BetaBrowserFileUploadConfig</a>
- <a href="https://pkg.go.dev/github.com/anthropics/anthropic-sdk-go/v2">anthropic</a>.<a href="https://pkg.go.dev/github.com/anthropics/anthropic-sdk-go/v2#BetaBrowserFileUploadInput">BetaBrowserFileUploadInput</a>
- <a href="https://pkg.go.dev/github.com/anthropics/anthropic-sdk-go/v2">anthropic</a>.<a href="https://pkg.go.dev/github.com/anthropics/anthropic-sdk-go/v2#BetaBrowserFileUploadToolUseBlock">BetaBrowserFileUploadToolUseBlock</a>
- <a href="https://pkg.go.dev/github.com/anthropics/anthropic-sdk-go/v2">anthropic</a>.<a href="https://pkg.go.dev/github.com/anthropics/anthropic-sdk-go/v2#BetaBrowserFindConfig">BetaBrowserFindConfig</a>
- <a href="https://pkg.go.dev/github.com/anthropics/anthropic-sdk-go/v2">anthropic</a>.<a href="https://pkg.go.dev/github.com/anthropics/anthropic-sdk-go/v2#BetaBrowserFindInput">BetaBrowserFindInput</a>
- <a href="https://pkg.go.dev/github.com/anthropics/anthropic-sdk-go/v2">anthropic</a>.<a href="https://pkg.go.dev/github.com/anthropics/anthropic-sdk-go/v2#BetaBrowserFindToolUseBlock">BetaBrowserFindToolUseBlock</a>
- <a href="https://pkg.go.dev/github.com/anthropics/anthropic-sdk-go/v2">anthropic</a>.<a href="https://pkg.go.dev/github.com/anthropics/anthropic-sdk-go/v2#BetaBrowserFormInputConfig">BetaBrowserFormInputConfig</a>
- <a href="https://pkg.go.dev/github.com/anthropics/anthropic-sdk-go/v2">anthropic</a>.<a href="https://pkg.go.dev/github.com/anthropics/anthropic-sdk-go/v2#BetaBrowserFormInputInput">BetaBrowserFormInputInput</a>
- <a href="https://pkg.go.dev/github.com/anthropics/anthropic-sdk-go/v2">anthropic</a>.<a href="https://pkg.go.dev/github.com/anthropics/anthropic-sdk-go/v2#BetaBrowserFormInputToolUseBlock">BetaBrowserFormInputToolUseBlock</a>
- <a href="https://pkg.go.dev/github.com/anthropics/anthropic-sdk-go/v2">anthropic</a>.<a href="https://pkg.go.dev/github.com/anthropics/anthropic-sdk-go/v2#BetaBrowserFormInputValueUnion">BetaBrowserFormInputValueUnion</a>
- <a href="https://pkg.go.dev/github.com/anthropics/anthropic-sdk-go/v2">anthropic</a>.<a href="https://pkg.go.dev/github.com/anthropics/anthropic-sdk-go/v2#BetaBrowserGetPageTextConfig">BetaBrowserGetPageTextConfig</a>
- <a href="https://pkg.go.dev/github.com/anthropics/anthropic-sdk-go/v2">anthropic</a>.<a href="https://pkg.go.dev/github.com/anthropics/anthropic-sdk-go/v2#BetaBrowserGetPageTextInput">BetaBrowserGetPageTextInput</a>
- <a href="https://pkg.go.dev/github.com/anthropics/anthropic-sdk-go/v2">anthropic</a>.<a href="https://pkg.go.dev/github.com/anthropics/anthropic-sdk-go/v2#BetaBrowserGetPageTextToolUseBlock">BetaBrowserGetPageTextToolUseBlock</a>
- <a href="https://pkg.go.dev/github.com/anthropics/anthropic-sdk-go/v2">anthropic</a>.<a href="https://pkg.go.dev/github.com/anthropics/anthropic-sdk-go/v2#BetaBrowserHoldKeyConfig">BetaBrowserHoldKeyConfig</a>
- <a href="https://pkg.go.dev/github.com/anthropics/anthropic-sdk-go/v2">anthropic</a>.<a href="https://pkg.go.dev/github.com/anthropics/anthropic-sdk-go/v2#BetaBrowserHoldKeyInput">BetaBrowserHoldKeyInput</a>
- <a href="https://pkg.go.dev/github.com/anthropics/anthropic-sdk-go/v2">anthropic</a>.<a href="https://pkg.go.dev/github.com/anthropics/anthropic-sdk-go/v2#BetaBrowserHoldKeyToolUseBlock">BetaBrowserHoldKeyToolUseBlock</a>
- <a href="https://pkg.go.dev/github.com/anthropics/anthropic-sdk-go/v2">anthropic</a>.<a href="https://pkg.go.dev/github.com/anthropics/anthropic-sdk-go/v2#BetaBrowserHoverConfig">BetaBrowserHoverConfig</a>
- <a href="https://pkg.go.dev/github.com/anthropics/anthropic-sdk-go/v2">anthropic</a>.<a href="https://pkg.go.dev/github.com/anthropics/anthropic-sdk-go/v2#BetaBrowserHoverInput">BetaBrowserHoverInput</a>
- <a href="https://pkg.go.dev/github.com/anthropics/anthropic-sdk-go/v2">anthropic</a>.<a href="https://pkg.go.dev/github.com/anthropics/anthropic-sdk-go/v2#BetaBrowserHoverToolUseBlock">BetaBrowserHoverToolUseBlock</a>
- <a href="https://pkg.go.dev/github.com/anthropics/anthropic-sdk-go/v2">anthropic</a>.<a href="https://pkg.go.dev/github.com/anthropics/anthropic-sdk-go/v2#BetaBrowserJavascriptExecConfig">BetaBrowserJavascriptExecConfig</a>
- <a href="https://pkg.go.dev/github.com/anthropics/anthropic-sdk-go/v2">anthropic</a>.<a href="https://pkg.go.dev/github.com/anthropics/anthropic-sdk-go/v2#BetaBrowserJavascriptExecInput">BetaBrowserJavascriptExecInput</a>
- <a href="https://pkg.go.dev/github.com/anthropics/anthropic-sdk-go/v2">anthropic</a>.<a href="https://pkg.go.dev/github.com/anthropics/anthropic-sdk-go/v2#BetaBrowserJavascriptExecToolUseBlock">BetaBrowserJavascriptExecToolUseBlock</a>
- <a href="https://pkg.go.dev/github.com/anthropics/anthropic-sdk-go/v2">anthropic</a>.<a href="https://pkg.go.dev/github.com/anthropics/anthropic-sdk-go/v2#BetaBrowserKeyConfig">BetaBrowserKeyConfig</a>
- <a href="https://pkg.go.dev/github.com/anthropics/anthropic-sdk-go/v2">anthropic</a>.<a href="https://pkg.go.dev/github.com/anthropics/anthropic-sdk-go/v2#BetaBrowserKeyInput">BetaBrowserKeyInput</a>
- <a href="https://pkg.go.dev/github.com/anthropics/anthropic-sdk-go/v2">anthropic</a>.<a href="https://pkg.go.dev/github.com/anthropics/anthropic-sdk-go/v2#BetaBrowserKeyToolUseBlock">BetaBrowserKeyToolUseBlock</a>
- <a href="https://pkg.go.dev/github.com/anthropics/anthropic-sdk-go/v2">anthropic</a>.<a href="https://pkg.go.dev/github.com/anthropics/anthropic-sdk-go/v2#BetaBrowserLeftClickConfig">BetaBrowserLeftClickConfig</a>
- <a href="https://pkg.go.dev/github.com/anthropics/anthropic-sdk-go/v2">anthropic</a>.<a href="https://pkg.go.dev/github.com/anthropics/anthropic-sdk-go/v2#BetaBrowserLeftClickDragConfig">BetaBrowserLeftClickDragConfig</a>
- <a href="https://pkg.go.dev/github.com/anthropics/anthropic-sdk-go/v2">anthropic</a>.<a href="https://pkg.go.dev/github.com/anthropics/anthropic-sdk-go/v2#BetaBrowserLeftClickDragInput">BetaBrowserLeftClickDragInput</a>
- <a href="https://pkg.go.dev/github.com/anthropics/anthropic-sdk-go/v2">anthropic</a>.<a href="https://pkg.go.dev/github.com/anthropics/anthropic-sdk-go/v2#BetaBrowserLeftClickDragToolUseBlock">BetaBrowserLeftClickDragToolUseBlock</a>
- <a href="https://pkg.go.dev/github.com/anthropics/anthropic-sdk-go/v2">anthropic</a>.<a href="https://pkg.go.dev/github.com/anthropics/anthropic-sdk-go/v2#BetaBrowserLeftClickInput">BetaBrowserLeftClickInput</a>
- <a href="https://pkg.go.dev/github.com/anthropics/anthropic-sdk-go/v2">anthropic</a>.<a href="https://pkg.go.dev/github.com/anthropics/anthropic-sdk-go/v2#BetaBrowserLeftClickToolUseBlock">BetaBrowserLeftClickToolUseBlock</a>
- <a href="https://pkg.go.dev/github.com/anthropics/anthropic-sdk-go/v2">anthropic</a>.<a href="https://pkg.go.dev/github.com/anthropics/anthropic-sdk-go/v2#BetaBrowserLeftMouseDownConfig">BetaBrowserLeftMouseDownConfig</a>
- <a href="https://pkg.go.dev/github.com/anthropics/anthropic-sdk-go/v2">anthropic</a>.<a href="https://pkg.go.dev/github.com/anthropics/anthropic-sdk-go/v2#BetaBrowserLeftMouseDownInput">BetaBrowserLeftMouseDownInput</a>
- <a href="https://pkg.go.dev/github.com/anthropics/anthropic-sdk-go/v2">anthropic</a>.<a href="https://pkg.go.dev/github.com/anthropics/anthropic-sdk-go/v2#BetaBrowserLeftMouseDownToolUseBlock">BetaBrowserLeftMouseDownToolUseBlock</a>
- <a href="https://pkg.go.dev/github.com/anthropics/anthropic-sdk-go/v2">anthropic</a>.<a href="https://pkg.go.dev/github.com/anthropics/anthropic-sdk-go/v2#BetaBrowserLeftMouseUpConfig">BetaBrowserLeftMouseUpConfig</a>
- <a href="https://pkg.go.dev/github.com/anthropics/anthropic-sdk-go/v2">anthropic</a>.<a href="https://pkg.go.dev/github.com/anthropics/anthropic-sdk-go/v2#BetaBrowserLeftMouseUpInput">BetaBrowserLeftMouseUpInput</a>
- <a href="https://pkg.go.dev/github.com/anthropics/anthropic-sdk-go/v2">anthropic</a>.<a href="https://pkg.go.dev/github.com/anthropics/anthropic-sdk-go/v2#BetaBrowserLeftMouseUpToolUseBlock">BetaBrowserLeftMouseUpToolUseBlock</a>
- <a href="https://pkg.go.dev/github.com/anthropics/anthropic-sdk-go/v2">anthropic</a>.<a href="https://pkg.go.dev/github.com/anthropics/anthropic-sdk-go/v2#BetaBrowserListTabsConfig">BetaBrowserListTabsConfig</a>
- <a href="https://pkg.go.dev/github.com/anthropics/anthropic-sdk-go/v2">anthropic</a>.<a href="https://pkg.go.dev/github.com/anthropics/anthropic-sdk-go/v2#BetaBrowserListTabsInput">BetaBrowserListTabsInput</a>
- <a href="https://pkg.go.dev/github.com/anthropics/anthropic-sdk-go/v2">anthropic</a>.<a href="https://pkg.go.dev/github.com/anthropics/anthropic-sdk-go/v2#BetaBrowserListTabsToolUseBlock">BetaBrowserListTabsToolUseBlock</a>
- <a href="https://pkg.go.dev/github.com/anthropics/anthropic-sdk-go/v2">anthropic</a>.<a href="https://pkg.go.dev/github.com/anthropics/anthropic-sdk-go/v2#BetaBrowserMiddleClickConfig">BetaBrowserMiddleClickConfig</a>
- <a href="https://pkg.go.dev/github.com/anthropics/anthropic-sdk-go/v2">anthropic</a>.<a href="https://pkg.go.dev/github.com/anthropics/anthropic-sdk-go/v2#BetaBrowserMiddleClickInput">BetaBrowserMiddleClickInput</a>
- <a href="https://pkg.go.dev/github.com/anthropics/anthropic-sdk-go/v2">anthropic</a>.<a href="https://pkg.go.dev/github.com/anthropics/anthropic-sdk-go/v2#BetaBrowserMiddleClickToolUseBlock">BetaBrowserMiddleClickToolUseBlock</a>
- <a href="https://pkg.go.dev/github.com/anthropics/anthropic-sdk-go/v2">anthropic</a>.<a href="https://pkg.go.dev/github.com/anthropics/anthropic-sdk-go/v2#BetaBrowserMouseMoveConfig">BetaBrowserMouseMoveConfig</a>
- <a href="https://pkg.go.dev/github.com/anthropics/anthropic-sdk-go/v2">anthropic</a>.<a href="https://pkg.go.dev/github.com/anthropics/anthropic-sdk-go/v2#BetaBrowserMouseMoveInput">BetaBrowserMouseMoveInput</a>
- <a href="https://pkg.go.dev/github.com/anthropics/anthropic-sdk-go/v2">anthropic</a>.<a href="https://pkg.go.dev/github.com/anthropics/anthropic-sdk-go/v2#BetaBrowserMouseMoveToolUseBlock">BetaBrowserMouseMoveToolUseBlock</a>
- <a href="https://pkg.go.dev/github.com/anthropics/anthropic-sdk-go/v2">anthropic</a>.<a href="https://pkg.go.dev/github.com/anthropics/anthropic-sdk-go/v2#BetaBrowserNavigateConfig">BetaBrowserNavigateConfig</a>
- <a href="https://pkg.go.dev/github.com/anthropics/anthropic-sdk-go/v2">anthropic</a>.<a href="https://pkg.go.dev/github.com/anthropics/anthropic-sdk-go/v2#BetaBrowserNavigateInput">BetaBrowserNavigateInput</a>
- <a href="https://pkg.go.dev/github.com/anthropics/anthropic-sdk-go/v2">anthropic</a>.<a href="https://pkg.go.dev/github.com/anthropics/anthropic-sdk-go/v2#BetaBrowserNavigateToolUseBlock">BetaBrowserNavigateToolUseBlock</a>
- <a href="https://pkg.go.dev/github.com/anthropics/anthropic-sdk-go/v2">anthropic</a>.<a href="https://pkg.go.dev/github.com/anthropics/anthropic-sdk-go/v2#BetaBrowserNewTabConfig">BetaBrowserNewTabConfig</a>
- <a href="https://pkg.go.dev/github.com/anthropics/anthropic-sdk-go/v2">anthropic</a>.<a href="https://pkg.go.dev/github.com/anthropics/anthropic-sdk-go/v2#BetaBrowserNewTabInput">BetaBrowserNewTabInput</a>
- <a href="https://pkg.go.dev/github.com/anthropics/anthropic-sdk-go/v2">anthropic</a>.<a href="https://pkg.go.dev/github.com/anthropics/anthropic-sdk-go/v2#BetaBrowserNewTabToolUseBlock">BetaBrowserNewTabToolUseBlock</a>
- <a href="https://pkg.go.dev/github.com/anthropics/anthropic-sdk-go/v2">anthropic</a>.<a href="https://pkg.go.dev/github.com/anthropics/anthropic-sdk-go/v2#BetaBrowserReadConsoleConfig">BetaBrowserReadConsoleConfig</a>
- <a href="https://pkg.go.dev/github.com/anthropics/anthropic-sdk-go/v2">anthropic</a>.<a href="https://pkg.go.dev/github.com/anthropics/anthropic-sdk-go/v2#BetaBrowserReadConsoleInput">BetaBrowserReadConsoleInput</a>
- <a href="https://pkg.go.dev/github.com/anthropics/anthropic-sdk-go/v2">anthropic</a>.<a href="https://pkg.go.dev/github.com/anthropics/anthropic-sdk-go/v2#BetaBrowserReadConsoleToolUseBlock">BetaBrowserReadConsoleToolUseBlock</a>
- <a href="https://pkg.go.dev/github.com/anthropics/anthropic-sdk-go/v2">anthropic</a>.<a href="https://pkg.go.dev/github.com/anthropics/anthropic-sdk-go/v2#BetaBrowserReadNetworkConfig">BetaBrowserReadNetworkConfig</a>
- <a href="https://pkg.go.dev/github.com/anthropics/anthropic-sdk-go/v2">anthropic</a>.<a href="https://pkg.go.dev/github.com/anthropics/anthropic-sdk-go/v2#BetaBrowserReadNetworkInput">BetaBrowserReadNetworkInput</a>
- <a href="https://pkg.go.dev/github.com/anthropics/anthropic-sdk-go/v2">anthropic</a>.<a href="https://pkg.go.dev/github.com/anthropics/anthropic-sdk-go/v2#BetaBrowserReadNetworkToolUseBlock">BetaBrowserReadNetworkToolUseBlock</a>
- <a href="https://pkg.go.dev/github.com/anthropics/anthropic-sdk-go/v2">anthropic</a>.<a href="https://pkg.go.dev/github.com/anthropics/anthropic-sdk-go/v2#BetaBrowserReadPageConfig">BetaBrowserReadPageConfig</a>
- <a href="https://pkg.go.dev/github.com/anthropics/anthropic-sdk-go/v2">anthropic</a>.<a href="https://pkg.go.dev/github.com/anthropics/anthropic-sdk-go/v2#BetaBrowserReadPageFilter">BetaBrowserReadPageFilter</a>
- <a href="https://pkg.go.dev/github.com/anthropics/anthropic-sdk-go/v2">anthropic</a>.<a href="https://pkg.go.dev/github.com/anthropics/anthropic-sdk-go/v2#BetaBrowserReadPageInput">BetaBrowserReadPageInput</a>
- <a href="https://pkg.go.dev/github.com/anthropics/anthropic-sdk-go/v2">anthropic</a>.<a href="https://pkg.go.dev/github.com/anthropics/anthropic-sdk-go/v2#BetaBrowserReadPageToolUseBlock">BetaBrowserReadPageToolUseBlock</a>
- <a href="https://pkg.go.dev/github.com/anthropics/anthropic-sdk-go/v2">anthropic</a>.<a href="https://pkg.go.dev/github.com/anthropics/anthropic-sdk-go/v2#BetaBrowserRefTarget">BetaBrowserRefTarget</a>
- <a href="https://pkg.go.dev/github.com/anthropics/anthropic-sdk-go/v2">anthropic</a>.<a href="https://pkg.go.dev/github.com/anthropics/anthropic-sdk-go/v2#BetaBrowserRightClickConfig">BetaBrowserRightClickConfig</a>
- <a href="https://pkg.go.dev/github.com/anthropics/anthropic-sdk-go/v2">anthropic</a>.<a href="https://pkg.go.dev/github.com/anthropics/anthropic-sdk-go/v2#BetaBrowserRightClickInput">BetaBrowserRightClickInput</a>
- <a href="https://pkg.go.dev/github.com/anthropics/anthropic-sdk-go/v2">anthropic</a>.<a href="https://pkg.go.dev/github.com/anthropics/anthropic-sdk-go/v2#BetaBrowserRightClickToolUseBlock">BetaBrowserRightClickToolUseBlock</a>
- <a href="https://pkg.go.dev/github.com/anthropics/anthropic-sdk-go/v2">anthropic</a>.<a href="https://pkg.go.dev/github.com/anthropics/anthropic-sdk-go/v2#BetaBrowserScreenshotConfig">BetaBrowserScreenshotConfig</a>
- <a href="https://pkg.go.dev/github.com/anthropics/anthropic-sdk-go/v2">anthropic</a>.<a href="https://pkg.go.dev/github.com/anthropics/anthropic-sdk-go/v2#BetaBrowserScreenshotInput">BetaBrowserScreenshotInput</a>
- <a href="https://pkg.go.dev/github.com/anthropics/anthropic-sdk-go/v2">anthropic</a>.<a href="https://pkg.go.dev/github.com/anthropics/anthropic-sdk-go/v2#BetaBrowserScreenshotToolUseBlock">BetaBrowserScreenshotToolUseBlock</a>
- <a href="https://pkg.go.dev/github.com/anthropics/anthropic-sdk-go/v2">anthropic</a>.<a href="https://pkg.go.dev/github.com/anthropics/anthropic-sdk-go/v2#BetaBrowserScrollConfig">BetaBrowserScrollConfig</a>
- <a href="https://pkg.go.dev/github.com/anthropics/anthropic-sdk-go/v2">anthropic</a>.<a href="https://pkg.go.dev/github.com/anthropics/anthropic-sdk-go/v2#BetaBrowserScrollDirection">BetaBrowserScrollDirection</a>
- <a href="https://pkg.go.dev/github.com/anthropics/anthropic-sdk-go/v2">anthropic</a>.<a href="https://pkg.go.dev/github.com/anthropics/anthropic-sdk-go/v2#BetaBrowserScrollInput">BetaBrowserScrollInput</a>
- <a href="https://pkg.go.dev/github.com/anthropics/anthropic-sdk-go/v2">anthropic</a>.<a href="https://pkg.go.dev/github.com/anthropics/anthropic-sdk-go/v2#BetaBrowserScrollToConfig">BetaBrowserScrollToConfig</a>
- <a href="https://pkg.go.dev/github.com/anthropics/anthropic-sdk-go/v2">anthropic</a>.<a href="https://pkg.go.dev/github.com/anthropics/anthropic-sdk-go/v2#BetaBrowserScrollToInput">BetaBrowserScrollToInput</a>
- <a href="https://pkg.go.dev/github.com/anthropics/anthropic-sdk-go/v2">anthropic</a>.<a href="https://pkg.go.dev/github.com/anthropics/anthropic-sdk-go/v2#BetaBrowserScrollToToolUseBlock">BetaBrowserScrollToToolUseBlock</a>
- <a href="https://pkg.go.dev/github.com/anthropics/anthropic-sdk-go/v2">anthropic</a>.<a href="https://pkg.go.dev/github.com/anthropics/anthropic-sdk-go/v2#BetaBrowserScrollToolUseBlock">BetaBrowserScrollToolUseBlock</a>
- <a href="https://pkg.go.dev/github.com/anthropics/anthropic-sdk-go/v2">anthropic</a>.<a href="https://pkg.go.dev/github.com/anthropics/anthropic-sdk-go/v2#BetaBrowserSwitchTabConfig">BetaBrowserSwitchTabConfig</a>
- <a href="https://pkg.go.dev/github.com/anthropics/anthropic-sdk-go/v2">anthropic</a>.<a href="https://pkg.go.dev/github.com/anthropics/anthropic-sdk-go/v2#BetaBrowserSwitchTabInput">BetaBrowserSwitchTabInput</a>
- <a href="https://pkg.go.dev/github.com/anthropics/anthropic-sdk-go/v2">anthropic</a>.<a href="https://pkg.go.dev/github.com/anthropics/anthropic-sdk-go/v2#BetaBrowserSwitchTabToolUseBlock">BetaBrowserSwitchTabToolUseBlock</a>
- <a href="https://pkg.go.dev/github.com/anthropics/anthropic-sdk-go/v2">anthropic</a>.<a href="https://pkg.go.dev/github.com/anthropics/anthropic-sdk-go/v2#BetaBrowserToolUseBlockUnion">BetaBrowserToolUseBlockUnion</a>
- <a href="https://pkg.go.dev/github.com/anthropics/anthropic-sdk-go/v2">anthropic</a>.<a href="https://pkg.go.dev/github.com/anthropics/anthropic-sdk-go/v2#BetaBrowserToolset20260801">BetaBrowserToolset20260801</a>
- <a href="https://pkg.go.dev/github.com/anthropics/anthropic-sdk-go/v2">anthropic</a>.<a href="https://pkg.go.dev/github.com/anthropics/anthropic-sdk-go/v2#BetaBrowserToolsetConfigs">BetaBrowserToolsetConfigs</a>
- <a href="https://pkg.go.dev/github.com/anthropics/anthropic-sdk-go/v2">anthropic</a>.<a href="https://pkg.go.dev/github.com/anthropics/anthropic-sdk-go/v2#BetaBrowserTripleClickConfig">BetaBrowserTripleClickConfig</a>
- <a href="https://pkg.go.dev/github.com/anthropics/anthropic-sdk-go/v2">anthropic</a>.<a href="https://pkg.go.dev/github.com/anthropics/anthropic-sdk-go/v2#BetaBrowserTripleClickInput">BetaBrowserTripleClickInput</a>
- <a href="https://pkg.go.dev/github.com/anthropics/anthropic-sdk-go/v2">anthropic</a>.<a href="https://pkg.go.dev/github.com/anthropics/anthropic-sdk-go/v2#BetaBrowserTripleClickToolUseBlock">BetaBrowserTripleClickToolUseBlock</a>
- <a href="https://pkg.go.dev/github.com/anthropics/anthropic-sdk-go/v2">anthropic</a>.<a href="https://pkg.go.dev/github.com/anthropics/anthropic-sdk-go/v2#BetaBrowserTypeConfig">BetaBrowserTypeConfig</a>
- <a href="https://pkg.go.dev/github.com/anthropics/anthropic-sdk-go/v2">anthropic</a>.<a href="https://pkg.go.dev/github.com/anthropics/anthropic-sdk-go/v2#BetaBrowserTypeInput">BetaBrowserTypeInput</a>
- <a href="https://pkg.go.dev/github.com/anthropics/anthropic-sdk-go/v2">anthropic</a>.<a href="https://pkg.go.dev/github.com/anthropics/anthropic-sdk-go/v2#BetaBrowserTypeToolUseBlock">BetaBrowserTypeToolUseBlock</a>
- <a href="https://pkg.go.dev/github.com/anthropics/anthropic-sdk-go/v2">anthropic</a>.<a href="https://pkg.go.dev/github.com/anthropics/anthropic-sdk-go/v2#BetaBrowserWaitConfig">BetaBrowserWaitConfig</a>
- <a href="https://pkg.go.dev/github.com/anthropics/anthropic-sdk-go/v2">anthropic</a>.<a href="https://pkg.go.dev/github.com/anthropics/anthropic-sdk-go/v2#BetaBrowserWaitInput">BetaBrowserWaitInput</a>
- <a href="https://pkg.go.dev/github.com/anthropics/anthropic-sdk-go/v2">anthropic</a>.<a href="https://pkg.go.dev/github.com/anthropics/anthropic-sdk-go/v2#BetaBrowserWaitToolUseBlock">BetaBrowserWaitToolUseBlock</a>
- <a href="https://pkg.go.dev/github.com/anthropics/anthropic-sdk-go/v2">anthropic</a>.<a href="https://pkg.go.dev/github.com/anthropics/anthropic-sdk-go/v2#BetaBrowserZoomConfig">BetaBrowserZoomConfig</a>
- <a href="https://pkg.go.dev/github.com/anthropics/anthropic-sdk-go/v2">anthropic</a>.<a href="https://pkg.go.dev/github.com/anthropics/anthropic-sdk-go/v2#BetaBrowserZoomInput">BetaBrowserZoomInput</a>
- <a href="https://pkg.go.dev/github.com/anthropics/anthropic-sdk-go/v2">anthropic</a>.<a href="https://pkg.go.dev/github.com/anthropics/anthropic-sdk-go/v2#BetaBrowserZoomToolUseBlock">BetaBrowserZoomToolUseBlock</a>
- <a href="https://pkg.go.dev/github.com/anthropics/anthropic-sdk-go/v2">anthropic</a>.<a href="https://pkg.go.dev/github.com/anthropics/anthropic-sdk-go/v2#BetaCacheControlEphemeral">BetaCacheControlEphemeral</a>
- <a href="https://pkg.go.dev/github.com/anthropics/anthropic-sdk-go/v2">anthropic</a>.<a href="https://pkg.go.dev/github.com/anthropics/anthropic-sdk-go/v2#BetaCacheCreation">BetaCacheCreation</a>
- <a href="https://pkg.go.dev/github.com/anthropics/anthropic-sdk-go/v2">anthropic</a>.<a href="https://pkg.go.dev/github.com/anthropics/anthropic-sdk-go/v2#BetaCacheMissMessagesChanged">BetaCacheMissMessagesChanged</a>
- <a href="https://pkg.go.dev/github.com/anthropics/anthropic-sdk-go/v2">anthropic</a>.<a href="https://pkg.go.dev/github.com/anthropics/anthropic-sdk-go/v2#BetaCacheMissModelChanged">BetaCacheMissModelChanged</a>
- <a href="https://pkg.go.dev/github.com/anthropics/anthropic-sdk-go/v2">anthropic</a>.<a href="https://pkg.go.dev/github.com/anthropics/anthropic-sdk-go/v2#BetaCacheMissPreviousMessageNotFound">BetaCacheMissPreviousMessageNotFound</a>
- <a href="https://pkg.go.dev/github.com/anthropics/anthropic-sdk-go/v2">anthropic</a>.<a href="https://pkg.go.dev/github.com/anthropics/anthropic-sdk-go/v2#BetaCacheMissReasonUnion">BetaCacheMissReasonUnion</a>
- <a href="https://pkg.go.dev/github.com/anthropics/anthropic-sdk-go/v2">anthropic</a>.<a href="https://pkg.go.dev/github.com/anthropics/anthropic-sdk-go/v2#BetaCacheMissSystemChanged">BetaCacheMissSystemChanged</a>
- <a href="https://pkg.go.dev/github.com/anthropics/anthropic-sdk-go/v2">anthropic</a>.<a href="https://pkg.go.dev/github.com/anthropics/anthropic-sdk-go/v2#BetaCacheMissToolsChanged">BetaCacheMissToolsChanged</a>
- <a href="https://pkg.go.dev/github.com/anthropics/anthropic-sdk-go/v2">anthropic</a>.<a href="https://pkg.go.dev/github.com/anthropics/anthropic-sdk-go/v2#BetaCacheMissUnavailable">BetaCacheMissUnavailable</a>
- <a href="https://pkg.go.dev/github.com/anthropics/anthropic-sdk-go/v2">anthropic</a>.<a href="https://pkg.go.dev/github.com/anthropics/anthropic-sdk-go/v2#BetaCitationCharLocation">BetaCitationCharLocation</a>
- <a href="https://pkg.go.dev/github.com/anthropics/anthropic-sdk-go/v2">anthropic</a>.<a href="https://pkg.go.dev/github.com/anthropics/anthropic-sdk-go/v2#BetaCitationConfig">BetaCitationConfig</a>
- <a href="https://pkg.go.dev/github.com/anthropics/anthropic-sdk-go/v2">anthropic</a>.<a href="https://pkg.go.dev/github.com/anthropics/anthropic-sdk-go/v2#BetaCitationContentBlockLocation">BetaCitationContentBlockLocation</a>
- <a href="https://pkg.go.dev/github.com/anthropics/anthropic-sdk-go/v2">anthropic</a>.<a href="https://pkg.go.dev/github.com/anthropics/anthropic-sdk-go/v2#BetaCitationPageLocation">BetaCitationPageLocation</a>
- <a href="https://pkg.go.dev/github.com/anthropics/anthropic-sdk-go/v2">anthropic</a>.<a href="https://pkg.go.dev/github.com/anthropics/anthropic-sdk-go/v2#BetaCitationSearchResultLocation">BetaCitationSearchResultLocation</a>
- <a href="https://pkg.go.dev/github.com/anthropics/anthropic-sdk-go/v2">anthropic</a>.<a href="https://pkg.go.dev/github.com/anthropics/anthropic-sdk-go/v2#BetaCitationsConfigParamResp">BetaCitationsConfigParamResp</a>
- <a href="https://pkg.go.dev/github.com/anthropics/anthropic-sdk-go/v2">anthropic</a>.<a href="https://pkg.go.dev/github.com/anthropics/anthropic-sdk-go/v2#BetaCitationsDelta">BetaCitationsDelta</a>
- <a href="https://pkg.go.dev/github.com/anthropics/anthropic-sdk-go/v2">anthropic</a>.<a href="https://pkg.go.dev/github.com/anthropics/anthropic-sdk-go/v2#BetaCitationsWebSearchResultLocation">BetaCitationsWebSearchResultLocation</a>
- <a href="https://pkg.go.dev/github.com/anthropics/anthropic-sdk-go/v2">anthropic</a>.<a href="https://pkg.go.dev/github.com/anthropics/anthropic-sdk-go/v2#BetaClearThinking20251015EditResponse">BetaClearThinking20251015EditResponse</a>
- <a href="https://pkg.go.dev/github.com/anthropics/anthropic-sdk-go/v2">anthropic</a>.<a href="https://pkg.go.dev/github.com/anthropics/anthropic-sdk-go/v2#BetaClearToolUses20250919EditResponse">BetaClearToolUses20250919EditResponse</a>
- <a href="https://pkg.go.dev/github.com/anthropics/anthropic-sdk-go/v2">anthropic</a>.<a href="https://pkg.go.dev/github.com/anthropics/anthropic-sdk-go/v2#BetaCodeExecutionOutputBlock">BetaCodeExecutionOutputBlock</a>
- <a href="https://pkg.go.dev/github.com/anthropics/anthropic-sdk-go/v2">anthropic</a>.<a href="https://pkg.go.dev/github.com/anthropics/anthropic-sdk-go/v2#BetaCodeExecutionResultBlock">BetaCodeExecutionResultBlock</a>
- <a href="https://pkg.go.dev/github.com/anthropics/anthropic-sdk-go/v2">anthropic</a>.<a href="https://pkg.go.dev/github.com/anthropics/anthropic-sdk-go/v2#BetaCodeExecutionTool20250522">BetaCodeExecutionTool20250522</a>
- <a href="https://pkg.go.dev/github.com/anthropics/anthropic-sdk-go/v2">anthropic</a>.<a href="https://pkg.go.dev/github.com/anthropics/anthropic-sdk-go/v2#BetaCodeExecutionTool20250825">BetaCodeExecutionTool20250825</a>
- <a href="https://pkg.go.dev/github.com/anthropics/anthropic-sdk-go/v2">anthropic</a>.<a href="https://pkg.go.dev/github.com/anthropics/anthropic-sdk-go/v2#BetaCodeExecutionTool20260120">BetaCodeExecutionTool20260120</a>
- <a href="https://pkg.go.dev/github.com/anthropics/anthropic-sdk-go/v2">anthropic</a>.<a href="https://pkg.go.dev/github.com/anthropics/anthropic-sdk-go/v2#BetaCodeExecutionTool20260521">BetaCodeExecutionTool20260521</a>
- <a href="https://pkg.go.dev/github.com/anthropics/anthropic-sdk-go/v2">anthropic</a>.<a href="https://pkg.go.dev/github.com/anthropics/anthropic-sdk-go/v2#BetaCodeExecutionToolResultBlock">BetaCodeExecutionToolResultBlock</a>
- <a href="https://pkg.go.dev/github.com/anthropics/anthropic-sdk-go/v2">anthropic</a>.<a href="https://pkg.go.dev/github.com/anthropics/anthropic-sdk-go/v2#BetaCodeExecutionToolResultBlockContentUnion">BetaCodeExecutionToolResultBlockContentUnion</a>
- <a href="https://pkg.go.dev/github.com/anthropics/anthropic-sdk-go/v2">anthropic</a>.<a href="https://pkg.go.dev/github.com/anthropics/anthropic-sdk-go/v2#BetaCodeExecutionToolResultErrorCode">BetaCodeExecutionToolResultErrorCode</a>
- <a href="https://pkg.go.dev/github.com/anthropics/anthropic-sdk-go/v2">anthropic</a>.<a href="https://pkg.go.dev/github.com/anthropics/anthropic-sdk-go/v2#BetaCodeExecutionToolResultErrorObject">BetaCodeExecutionToolResultErrorObject</a>
- <a href="https://pkg.go.dev/github.com/anthropics/anthropic-sdk-go/v2">anthropic</a>.<a href="https://pkg.go.dev/github.com/anthropics/anthropic-sdk-go/v2#BetaCompactionBlock">BetaCompactionBlock</a>
- <a href="https://pkg.go.dev/github.com/anthropics/anthropic-sdk-go/v2">anthropic</a>.<a href="https://pkg.go.dev/github.com/anthropics/anthropic-sdk-go/v2#BetaCompactionContentBlockDelta">BetaCompactionContentBlockDelta</a>
- <a href="https://pkg.go.dev/github.com/anthropics/anthropic-sdk-go/v2">anthropic</a>.<a href="https://pkg.go.dev/github.com/anthropics/anthropic-sdk-go/v2#BetaCompactionIterationUsage">BetaCompactionIterationUsage</a>
- <a href="https://pkg.go.dev/github.com/anthropics/anthropic-sdk-go/v2">anthropic</a>.<a href="https://pkg.go.dev/github.com/anthropics/anthropic-sdk-go/v2#BetaCompactionStopDetails">BetaCompactionStopDetails</a>
- <a href="https://pkg.go.dev/github.com/anthropics/anthropic-sdk-go/v2">anthropic</a>.<a href="https://pkg.go.dev/github.com/anthropics/anthropic-sdk-go/v2#BetaComputerCursorPositionConfig">BetaComputerCursorPositionConfig</a>
- <a href="https://pkg.go.dev/github.com/anthropics/anthropic-sdk-go/v2">anthropic</a>.<a href="https://pkg.go.dev/github.com/anthropics/anthropic-sdk-go/v2#BetaComputerCursorPositionInput">BetaComputerCursorPositionInput</a>
- <a href="https://pkg.go.dev/github.com/anthropics/anthropic-sdk-go/v2">anthropic</a>.<a href="https://pkg.go.dev/github.com/anthropics/anthropic-sdk-go/v2#BetaComputerCursorPositionToolUseBlock">BetaComputerCursorPositionToolUseBlock</a>
- <a href="https://pkg.go.dev/github.com/anthropics/anthropic-sdk-go/v2">anthropic</a>.<a href="https://pkg.go.dev/github.com/anthropics/anthropic-sdk-go/v2#BetaComputerDoubleClickConfig">BetaComputerDoubleClickConfig</a>
- <a href="https://pkg.go.dev/github.com/anthropics/anthropic-sdk-go/v2">anthropic</a>.<a href="https://pkg.go.dev/github.com/anthropics/anthropic-sdk-go/v2#BetaComputerDoubleClickInput">BetaComputerDoubleClickInput</a>
- <a href="https://pkg.go.dev/github.com/anthropics/anthropic-sdk-go/v2">anthropic</a>.<a href="https://pkg.go.dev/github.com/anthropics/anthropic-sdk-go/v2#BetaComputerDoubleClickToolUseBlock">BetaComputerDoubleClickToolUseBlock</a>
- <a href="https://pkg.go.dev/github.com/anthropics/anthropic-sdk-go/v2">anthropic</a>.<a href="https://pkg.go.dev/github.com/anthropics/anthropic-sdk-go/v2#BetaComputerHoldKeyConfig">BetaComputerHoldKeyConfig</a>
- <a href="https://pkg.go.dev/github.com/anthropics/anthropic-sdk-go/v2">anthropic</a>.<a href="https://pkg.go.dev/github.com/anthropics/anthropic-sdk-go/v2#BetaComputerHoldKeyInput">BetaComputerHoldKeyInput</a>
- <a href="https://pkg.go.dev/github.com/anthropics/anthropic-sdk-go/v2">anthropic</a>.<a href="https://pkg.go.dev/github.com/anthropics/anthropic-sdk-go/v2#BetaComputerHoldKeyToolUseBlock">BetaComputerHoldKeyToolUseBlock</a>
- <a href="https://pkg.go.dev/github.com/anthropics/anthropic-sdk-go/v2">anthropic</a>.<a href="https://pkg.go.dev/github.com/anthropics/anthropic-sdk-go/v2#BetaComputerKeyConfig">BetaComputerKeyConfig</a>
- <a href="https://pkg.go.dev/github.com/anthropics/anthropic-sdk-go/v2">anthropic</a>.<a href="https://pkg.go.dev/github.com/anthropics/anthropic-sdk-go/v2#BetaComputerKeyInput">BetaComputerKeyInput</a>
- <a href="https://pkg.go.dev/github.com/anthropics/anthropic-sdk-go/v2">anthropic</a>.<a href="https://pkg.go.dev/github.com/anthropics/anthropic-sdk-go/v2#BetaComputerKeyToolUseBlock">BetaComputerKeyToolUseBlock</a>
- <a href="https://pkg.go.dev/github.com/anthropics/anthropic-sdk-go/v2">anthropic</a>.<a href="https://pkg.go.dev/github.com/anthropics/anthropic-sdk-go/v2#BetaComputerLeftClickConfig">BetaComputerLeftClickConfig</a>
- <a href="https://pkg.go.dev/github.com/anthropics/anthropic-sdk-go/v2">anthropic</a>.<a href="https://pkg.go.dev/github.com/anthropics/anthropic-sdk-go/v2#BetaComputerLeftClickDragConfig">BetaComputerLeftClickDragConfig</a>
- <a href="https://pkg.go.dev/github.com/anthropics/anthropic-sdk-go/v2">anthropic</a>.<a href="https://pkg.go.dev/github.com/anthropics/anthropic-sdk-go/v2#BetaComputerLeftClickDragInput">BetaComputerLeftClickDragInput</a>
- <a href="https://pkg.go.dev/github.com/anthropics/anthropic-sdk-go/v2">anthropic</a>.<a href="https://pkg.go.dev/github.com/anthropics/anthropic-sdk-go/v2#BetaComputerLeftClickDragToolUseBlock">BetaComputerLeftClickDragToolUseBlock</a>
- <a href="https://pkg.go.dev/github.com/anthropics/anthropic-sdk-go/v2">anthropic</a>.<a href="https://pkg.go.dev/github.com/anthropics/anthropic-sdk-go/v2#BetaComputerLeftClickInput">BetaComputerLeftClickInput</a>
- <a href="https://pkg.go.dev/github.com/anthropics/anthropic-sdk-go/v2">anthropic</a>.<a href="https://pkg.go.dev/github.com/anthropics/anthropic-sdk-go/v2#BetaComputerLeftClickToolUseBlock">BetaComputerLeftClickToolUseBlock</a>
- <a href="https://pkg.go.dev/github.com/anthropics/anthropic-sdk-go/v2">anthropic</a>.<a href="https://pkg.go.dev/github.com/anthropics/anthropic-sdk-go/v2#BetaComputerLeftMouseDownConfig">BetaComputerLeftMouseDownConfig</a>
- <a href="https://pkg.go.dev/github.com/anthropics/anthropic-sdk-go/v2">anthropic</a>.<a href="https://pkg.go.dev/github.com/anthropics/anthropic-sdk-go/v2#BetaComputerLeftMouseDownInput">BetaComputerLeftMouseDownInput</a>
- <a href="https://pkg.go.dev/github.com/anthropics/anthropic-sdk-go/v2">anthropic</a>.<a href="https://pkg.go.dev/github.com/anthropics/anthropic-sdk-go/v2#BetaComputerLeftMouseDownToolUseBlock">BetaComputerLeftMouseDownToolUseBlock</a>
- <a href="https://pkg.go.dev/github.com/anthropics/anthropic-sdk-go/v2">anthropic</a>.<a href="https://pkg.go.dev/github.com/anthropics/anthropic-sdk-go/v2#BetaComputerLeftMouseUpConfig">BetaComputerLeftMouseUpConfig</a>
- <a href="https://pkg.go.dev/github.com/anthropics/anthropic-sdk-go/v2">anthropic</a>.<a href="https://pkg.go.dev/github.com/anthropics/anthropic-sdk-go/v2#BetaComputerLeftMouseUpInput">BetaComputerLeftMouseUpInput</a>
- <a href="https://pkg.go.dev/github.com/anthropics/anthropic-sdk-go/v2">anthropic</a>.<a href="https://pkg.go.dev/github.com/anthropics/anthropic-sdk-go/v2#BetaComputerLeftMouseUpToolUseBlock">BetaComputerLeftMouseUpToolUseBlock</a>
- <a href="https://pkg.go.dev/github.com/anthropics/anthropic-sdk-go/v2">anthropic</a>.<a href="https://pkg.go.dev/github.com/anthropics/anthropic-sdk-go/v2#BetaComputerMiddleClickConfig">BetaComputerMiddleClickConfig</a>
- <a href="https://pkg.go.dev/github.com/anthropics/anthropic-sdk-go/v2">anthropic</a>.<a href="https://pkg.go.dev/github.com/anthropics/anthropic-sdk-go/v2#BetaComputerMiddleClickInput">BetaComputerMiddleClickInput</a>
- <a href="https://pkg.go.dev/github.com/anthropics/anthropic-sdk-go/v2">anthropic</a>.<a href="https://pkg.go.dev/github.com/anthropics/anthropic-sdk-go/v2#BetaComputerMiddleClickToolUseBlock">BetaComputerMiddleClickToolUseBlock</a>
- <a href="https://pkg.go.dev/github.com/anthropics/anthropic-sdk-go/v2">anthropic</a>.<a href="https://pkg.go.dev/github.com/anthropics/anthropic-sdk-go/v2#BetaComputerMouseMoveConfig">BetaComputerMouseMoveConfig</a>
- <a href="https://pkg.go.dev/github.com/anthropics/anthropic-sdk-go/v2">anthropic</a>.<a href="https://pkg.go.dev/github.com/anthropics/anthropic-sdk-go/v2#BetaComputerMouseMoveInput">BetaComputerMouseMoveInput</a>
- <a href="https://pkg.go.dev/github.com/anthropics/anthropic-sdk-go/v2">anthropic</a>.<a href="https://pkg.go.dev/github.com/anthropics/anthropic-sdk-go/v2#BetaComputerMouseMoveToolUseBlock">BetaComputerMouseMoveToolUseBlock</a>
- <a href="https://pkg.go.dev/github.com/anthropics/anthropic-sdk-go/v2">anthropic</a>.<a href="https://pkg.go.dev/github.com/anthropics/anthropic-sdk-go/v2#BetaComputerRightClickConfig">BetaComputerRightClickConfig</a>
- <a href="https://pkg.go.dev/github.com/anthropics/anthropic-sdk-go/v2">anthropic</a>.<a href="https://pkg.go.dev/github.com/anthropics/anthropic-sdk-go/v2#BetaComputerRightClickInput">BetaComputerRightClickInput</a>
- <a href="https://pkg.go.dev/github.com/anthropics/anthropic-sdk-go/v2">anthropic</a>.<a href="https://pkg.go.dev/github.com/anthropics/anthropic-sdk-go/v2#BetaComputerRightClickToolUseBlock">BetaComputerRightClickToolUseBlock</a>
- <a href="https://pkg.go.dev/github.com/anthropics/anthropic-sdk-go/v2">anthropic</a>.<a href="https://pkg.go.dev/github.com/anthropics/anthropic-sdk-go/v2#BetaComputerScreenshotConfig">BetaComputerScreenshotConfig</a>
- <a href="https://pkg.go.dev/github.com/anthropics/anthropic-sdk-go/v2">anthropic</a>.<a href="https://pkg.go.dev/github.com/anthropics/anthropic-sdk-go/v2#BetaComputerScreenshotInput">BetaComputerScreenshotInput</a>
- <a href="https://pkg.go.dev/github.com/anthropics/anthropic-sdk-go/v2">anthropic</a>.<a href="https://pkg.go.dev/github.com/anthropics/anthropic-sdk-go/v2#BetaComputerScreenshotToolUseBlock">BetaComputerScreenshotToolUseBlock</a>
- <a href="https://pkg.go.dev/github.com/anthropics/anthropic-sdk-go/v2">anthropic</a>.<a href="https://pkg.go.dev/github.com/anthropics/anthropic-sdk-go/v2#BetaComputerScrollConfig">BetaComputerScrollConfig</a>
- <a href="https://pkg.go.dev/github.com/anthropics/anthropic-sdk-go/v2">anthropic</a>.<a href="https://pkg.go.dev/github.com/anthropics/anthropic-sdk-go/v2#BetaComputerScrollDirection">BetaComputerScrollDirection</a>
- <a href="https://pkg.go.dev/github.com/anthropics/anthropic-sdk-go/v2">anthropic</a>.<a href="https://pkg.go.dev/github.com/anthropics/anthropic-sdk-go/v2#BetaComputerScrollInput">BetaComputerScrollInput</a>
- <a href="https://pkg.go.dev/github.com/anthropics/anthropic-sdk-go/v2">anthropic</a>.<a href="https://pkg.go.dev/github.com/anthropics/anthropic-sdk-go/v2#BetaComputerScrollToolUseBlock">BetaComputerScrollToolUseBlock</a>
- <a href="https://pkg.go.dev/github.com/anthropics/anthropic-sdk-go/v2">anthropic</a>.<a href="https://pkg.go.dev/github.com/anthropics/anthropic-sdk-go/v2#BetaComputerToolUseBlockUnion">BetaComputerToolUseBlockUnion</a>
- <a href="https://pkg.go.dev/github.com/anthropics/anthropic-sdk-go/v2">anthropic</a>.<a href="https://pkg.go.dev/github.com/anthropics/anthropic-sdk-go/v2#BetaComputerToolset20260801">BetaComputerToolset20260801</a>
- <a href="https://pkg.go.dev/github.com/anthropics/anthropic-sdk-go/v2">anthropic</a>.<a href="https://pkg.go.dev/github.com/anthropics/anthropic-sdk-go/v2#BetaComputerToolsetConfigs">BetaComputerToolsetConfigs</a>
- <a href="https://pkg.go.dev/github.com/anthropics/anthropic-sdk-go/v2">anthropic</a>.<a href="https://pkg.go.dev/github.com/anthropics/anthropic-sdk-go/v2#BetaComputerTripleClickConfig">BetaComputerTripleClickConfig</a>
- <a href="https://pkg.go.dev/github.com/anthropics/anthropic-sdk-go/v2">anthropic</a>.<a href="https://pkg.go.dev/github.com/anthropics/anthropic-sdk-go/v2#BetaComputerTripleClickInput">BetaComputerTripleClickInput</a>
- <a href="https://pkg.go.dev/github.com/anthropics/anthropic-sdk-go/v2">anthropic</a>.<a href="https://pkg.go.dev/github.com/anthropics/anthropic-sdk-go/v2#BetaComputerTripleClickToolUseBlock">BetaComputerTripleClickToolUseBlock</a>
- <a href="https://pkg.go.dev/github.com/anthropics/anthropic-sdk-go/v2">anthropic</a>.<a href="https://pkg.go.dev/github.com/anthropics/anthropic-sdk-go/v2#BetaComputerTypeConfig">BetaComputerTypeConfig</a>
- <a href="https://pkg.go.dev/github.com/anthropics/anthropic-sdk-go/v2">anthropic</a>.<a href="https://pkg.go.dev/github.com/anthropics/anthropic-sdk-go/v2#BetaComputerTypeInput">BetaComputerTypeInput</a>
- <a href="https://pkg.go.dev/github.com/anthropics/anthropic-sdk-go/v2">anthropic</a>.<a href="https://pkg.go.dev/github.com/anthropics/anthropic-sdk-go/v2#BetaComputerTypeToolUseBlock">BetaComputerTypeToolUseBlock</a>
- <a href="https://pkg.go.dev/github.com/anthropics/anthropic-sdk-go/v2">anthropic</a>.<a href="https://pkg.go.dev/github.com/anthropics/anthropic-sdk-go/v2#BetaComputerWaitConfig">BetaComputerWaitConfig</a>
- <a href="https://pkg.go.dev/github.com/anthropics/anthropic-sdk-go/v2">anthropic</a>.<a href="https://pkg.go.dev/github.com/anthropics/anthropic-sdk-go/v2#BetaComputerWaitInput">BetaComputerWaitInput</a>
- <a href="https://pkg.go.dev/github.com/anthropics/anthropic-sdk-go/v2">anthropic</a>.<a href="https://pkg.go.dev/github.com/anthropics/anthropic-sdk-go/v2#BetaComputerWaitToolUseBlock">BetaComputerWaitToolUseBlock</a>
- <a href="https://pkg.go.dev/github.com/anthropics/anthropic-sdk-go/v2">anthropic</a>.<a href="https://pkg.go.dev/github.com/anthropics/anthropic-sdk-go/v2#BetaComputerZoomConfig">BetaComputerZoomConfig</a>
- <a href="https://pkg.go.dev/github.com/anthropics/anthropic-sdk-go/v2">anthropic</a>.<a href="https://pkg.go.dev/github.com/anthropics/anthropic-sdk-go/v2#BetaComputerZoomInput">BetaComputerZoomInput</a>
- <a href="https://pkg.go.dev/github.com/anthropics/anthropic-sdk-go/v2">anthropic</a>.<a href="https://pkg.go.dev/github.com/anthropics/anthropic-sdk-go/v2#BetaComputerZoomToolUseBlock">BetaComputerZoomToolUseBlock</a>
- <a href="https://pkg.go.dev/github.com/anthropics/anthropic-sdk-go/v2">anthropic</a>.<a href="https://pkg.go.dev/github.com/anthropics/anthropic-sdk-go/v2#BetaContainer">BetaContainer</a>
- <a href="https://pkg.go.dev/github.com/anthropics/anthropic-sdk-go/v2">anthropic</a>.<a href="https://pkg.go.dev/github.com/anthropics/anthropic-sdk-go/v2#BetaContainerSkill">BetaContainerSkill</a>
- <a href="https://pkg.go.dev/github.com/anthropics/anthropic-sdk-go/v2">anthropic</a>.<a href="https://pkg.go.dev/github.com/anthropics/anthropic-sdk-go/v2#BetaContainerUploadBlock">BetaContainerUploadBlock</a>
- <a href="https://pkg.go.dev/github.com/anthropics/anthropic-sdk-go/v2">anthropic</a>.<a href="https://pkg.go.dev/github.com/anthropics/anthropic-sdk-go/v2#BetaContentBlockUnion">BetaContentBlockUnion</a>
- <a href="https://pkg.go.dev/github.com/anthropics/anthropic-sdk-go/v2">anthropic</a>.<a href="https://pkg.go.dev/github.com/anthropics/anthropic-sdk-go/v2#BetaContextManagementResponse">BetaContextManagementResponse</a>
- <a href="https://pkg.go.dev/github.com/anthropics/anthropic-sdk-go/v2">anthropic</a>.<a href="https://pkg.go.dev/github.com/anthropics/anthropic-sdk-go/v2#BetaCountTokensContextManagementResponse">BetaCountTokensContextManagementResponse</a>
- <a href="https://pkg.go.dev/github.com/anthropics/anthropic-sdk-go/v2">anthropic</a>.<a href="https://pkg.go.dev/github.com/anthropics/anthropic-sdk-go/v2#BetaDiagnostics">BetaDiagnostics</a>
- <a href="https://pkg.go.dev/github.com/anthropics/anthropic-sdk-go/v2">anthropic</a>.<a href="https://pkg.go.dev/github.com/anthropics/anthropic-sdk-go/v2#BetaDirectCaller">BetaDirectCaller</a>
- <a href="https://pkg.go.dev/github.com/anthropics/anthropic-sdk-go/v2">anthropic</a>.<a href="https://pkg.go.dev/github.com/anthropics/anthropic-sdk-go/v2#BetaDocumentBlock">BetaDocumentBlock</a>
- <a href="https://pkg.go.dev/github.com/anthropics/anthropic-sdk-go/v2">anthropic</a>.<a href="https://pkg.go.dev/github.com/anthropics/anthropic-sdk-go/v2#BetaEncryptedCodeExecutionResultBlock">BetaEncryptedCodeExecutionResultBlock</a>
- <a href="https://pkg.go.dev/github.com/anthropics/anthropic-sdk-go/v2">anthropic</a>.<a href="https://pkg.go.dev/github.com/anthropics/anthropic-sdk-go/v2#BetaEndTurnStopDetails">BetaEndTurnStopDetails</a>
- <a href="https://pkg.go.dev/github.com/anthropics/anthropic-sdk-go/v2">anthropic</a>.<a href="https://pkg.go.dev/github.com/anthropics/anthropic-sdk-go/v2#BetaFallbackBlock">BetaFallbackBlock</a>
- <a href="https://pkg.go.dev/github.com/anthropics/anthropic-sdk-go/v2">anthropic</a>.<a href="https://pkg.go.dev/github.com/anthropics/anthropic-sdk-go/v2#BetaFallbackCreditNotApplied">BetaFallbackCreditNotApplied</a>
- <a href="https://pkg.go.dev/github.com/anthropics/anthropic-sdk-go/v2">anthropic</a>.<a href="https://pkg.go.dev/github.com/anthropics/anthropic-sdk-go/v2#BetaFallbackCreditRedeemed">BetaFallbackCreditRedeemed</a>
- <a href="https://pkg.go.dev/github.com/anthropics/anthropic-sdk-go/v2">anthropic</a>.<a href="https://pkg.go.dev/github.com/anthropics/anthropic-sdk-go/v2#BetaFallbackCreditUsage">BetaFallbackCreditUsage</a>
- <a href="https://pkg.go.dev/github.com/anthropics/anthropic-sdk-go/v2">anthropic</a>.<a href="https://pkg.go.dev/github.com/anthropics/anthropic-sdk-go/v2#BetaFallbackInfo">BetaFallbackInfo</a>
- <a href="https://pkg.go.dev/github.com/anthropics/anthropic-sdk-go/v2">anthropic</a>.<a href="https://pkg.go.dev/github.com/anthropics/anthropic-sdk-go/v2#BetaFallbackMessageIterationUsage">BetaFallbackMessageIterationUsage</a>
- <a href="https://pkg.go.dev/github.com/anthropics/anthropic-sdk-go/v2">anthropic</a>.<a href="https://pkg.go.dev/github.com/anthropics/anthropic-sdk-go/v2#BetaFallbackRefusalTrigger">BetaFallbackRefusalTrigger</a>
- <a href="https://pkg.go.dev/github.com/anthropics/anthropic-sdk-go/v2">anthropic</a>.<a href="https://pkg.go.dev/github.com/anthropics/anthropic-sdk-go/v2#BetaIncompleteContentBlockUnion">BetaIncompleteContentBlockUnion</a>
- <a href="https://pkg.go.dev/github.com/anthropics/anthropic-sdk-go/v2">anthropic</a>.<a href="https://pkg.go.dev/github.com/anthropics/anthropic-sdk-go/v2#BetaIncompleteMCPToolUseBlock">BetaIncompleteMCPToolUseBlock</a>
- <a href="https://pkg.go.dev/github.com/anthropics/anthropic-sdk-go/v2">anthropic</a>.<a href="https://pkg.go.dev/github.com/anthropics/anthropic-sdk-go/v2#BetaIncompleteServerToolUseBlock">BetaIncompleteServerToolUseBlock</a>
- <a href="https://pkg.go.dev/github.com/anthropics/anthropic-sdk-go/v2">anthropic</a>.<a href="https://pkg.go.dev/github.com/anthropics/anthropic-sdk-go/v2#BetaIncompleteTextBlock">BetaIncompleteTextBlock</a>
- <a href="https://pkg.go.dev/github.com/anthropics/anthropic-sdk-go/v2">anthropic</a>.<a href="https://pkg.go.dev/github.com/anthropics/anthropic-sdk-go/v2#BetaIncompleteThinkingBlock">BetaIncompleteThinkingBlock</a>
- <a href="https://pkg.go.dev/github.com/anthropics/anthropic-sdk-go/v2">anthropic</a>.<a href="https://pkg.go.dev/github.com/anthropics/anthropic-sdk-go/v2#BetaIncompleteToolUseBlock">BetaIncompleteToolUseBlock</a>
- <a href="https://pkg.go.dev/github.com/anthropics/anthropic-sdk-go/v2">anthropic</a>.<a href="https://pkg.go.dev/github.com/anthropics/anthropic-sdk-go/v2#BetaInputJSONDelta">BetaInputJSONDelta</a>
- <a href="https://pkg.go.dev/github.com/anthropics/anthropic-sdk-go/v2">anthropic</a>.<a href="https://pkg.go.dev/github.com/anthropics/anthropic-sdk-go/v2#BetaInputTransformationUnion">BetaInputTransformationUnion</a>
- <a href="https://pkg.go.dev/github.com/anthropics/anthropic-sdk-go/v2">anthropic</a>.<a href="https://pkg.go.dev/github.com/anthropics/anthropic-sdk-go/v2#BetaIterationsUsage">BetaIterationsUsage</a>
- <a href="https://pkg.go.dev/github.com/anthropics/anthropic-sdk-go/v2">anthropic</a>.<a href="https://pkg.go.dev/github.com/anthropics/anthropic-sdk-go/v2#BetaMaxTokensStopDetails">BetaMaxTokensStopDetails</a>
- <a href="https://pkg.go.dev/github.com/anthropics/anthropic-sdk-go/v2">anthropic</a>.<a href="https://pkg.go.dev/github.com/anthropics/anthropic-sdk-go/v2#BetaMCPTool">BetaMCPTool</a>
- <a href="https://pkg.go.dev/github.com/anthropics/anthropic-sdk-go/v2">anthropic</a>.<a href="https://pkg.go.dev/github.com/anthropics/anthropic-sdk-go/v2#BetaMCPToolConfig">BetaMCPToolConfig</a>
- <a href="https://pkg.go.dev/github.com/anthropics/anthropic-sdk-go/v2">anthropic</a>.<a href="https://pkg.go.dev/github.com/anthropics/anthropic-sdk-go/v2#BetaMCPToolDefaultConfig">BetaMCPToolDefaultConfig</a>
- <a href="https://pkg.go.dev/github.com/anthropics/anthropic-sdk-go/v2">anthropic</a>.<a href="https://pkg.go.dev/github.com/anthropics/anthropic-sdk-go/v2#BetaMCPToolListingBlock">BetaMCPToolListingBlock</a>
- <a href="https://pkg.go.dev/github.com/anthropics/anthropic-sdk-go/v2">anthropic</a>.<a href="https://pkg.go.dev/github.com/anthropics/anthropic-sdk-go/v2#BetaMCPToolParamResp">BetaMCPToolParamResp</a>
- <a href="https://pkg.go.dev/github.com/anthropics/anthropic-sdk-go/v2">anthropic</a>.<a href="https://pkg.go.dev/github.com/anthropics/anthropic-sdk-go/v2#BetaMCPToolResultBlock">BetaMCPToolResultBlock</a>
- <a href="https://pkg.go.dev/github.com/anthropics/anthropic-sdk-go/v2">anthropic</a>.<a href="https://pkg.go.dev/github.com/anthropics/anthropic-sdk-go/v2#BetaMCPToolResultContentUnion">BetaMCPToolResultContentUnion</a>
- <a href="https://pkg.go.dev/github.com/anthropics/anthropic-sdk-go/v2">anthropic</a>.<a href="https://pkg.go.dev/github.com/anthropics/anthropic-sdk-go/v2#BetaMCPToolResultImageBlock">BetaMCPToolResultImageBlock</a>
- <a href="https://pkg.go.dev/github.com/anthropics/anthropic-sdk-go/v2">anthropic</a>.<a href="https://pkg.go.dev/github.com/anthropics/anthropic-sdk-go/v2#BetaMCPToolUseBlock">BetaMCPToolUseBlock</a>
- <a href="https://pkg.go.dev/github.com/anthropics/anthropic-sdk-go/v2">anthropic</a>.<a href="https://pkg.go.dev/github.com/anthropics/anthropic-sdk-go/v2#BetaMCPToolset">BetaMCPToolset</a>
- <a href="https://pkg.go.dev/github.com/anthropics/anthropic-sdk-go/v2">anthropic</a>.<a href="https://pkg.go.dev/github.com/anthropics/anthropic-sdk-go/v2#BetaMemoryTool20250818">BetaMemoryTool20250818</a>
- <a href="https://pkg.go.dev/github.com/anthropics/anthropic-sdk-go/v2">anthropic</a>.<a href="https://pkg.go.dev/github.com/anthropics/anthropic-sdk-go/v2#BetaMemoryTool20250818CommandUnion">BetaMemoryTool20250818CommandUnion</a>
- <a href="https://pkg.go.dev/github.com/anthropics/anthropic-sdk-go/v2">anthropic</a>.<a href="https://pkg.go.dev/github.com/anthropics/anthropic-sdk-go/v2#BetaMemoryTool20250818CreateCommand">BetaMemoryTool20250818CreateCommand</a>
- <a href="https://pkg.go.dev/github.com/anthropics/anthropic-sdk-go/v2">anthropic</a>.<a href="https://pkg.go.dev/github.com/anthropics/anthropic-sdk-go/v2#BetaMemoryTool20250818DeleteCommand">BetaMemoryTool20250818DeleteCommand</a>
- <a href="https://pkg.go.dev/github.com/anthropics/anthropic-sdk-go/v2">anthropic</a>.<a href="https://pkg.go.dev/github.com/anthropics/anthropic-sdk-go/v2#BetaMemoryTool20250818InsertCommand">BetaMemoryTool20250818InsertCommand</a>
- <a href="https://pkg.go.dev/github.com/anthropics/anthropic-sdk-go/v2">anthropic</a>.<a href="https://pkg.go.dev/github.com/anthropics/anthropic-sdk-go/v2#BetaMemoryTool20250818RenameCommand">BetaMemoryTool20250818RenameCommand</a>
- <a href="https://pkg.go.dev/github.com/anthropics/anthropic-sdk-go/v2">anthropic</a>.<a href="https://pkg.go.dev/github.com/anthropics/anthropic-sdk-go/v2#BetaMemoryTool20250818StrReplaceCommand">BetaMemoryTool20250818StrReplaceCommand</a>
- <a href="https://pkg.go.dev/github.com/anthropics/anthropic-sdk-go/v2">anthropic</a>.<a href="https://pkg.go.dev/github.com/anthropics/anthropic-sdk-go/v2#BetaMemoryTool20250818ViewCommand">BetaMemoryTool20250818ViewCommand</a>
- <a href="https://pkg.go.dev/github.com/anthropics/anthropic-sdk-go/v2">anthropic</a>.<a href="https://pkg.go.dev/github.com/anthropics/anthropic-sdk-go/v2#BetaMessage">BetaMessage</a>
- <a href="https://pkg.go.dev/github.com/anthropics/anthropic-sdk-go/v2">anthropic</a>.<a href="https://pkg.go.dev/github.com/anthropics/anthropic-sdk-go/v2#BetaMessageDeltaUsage">BetaMessageDeltaUsage</a>
- <a href="https://pkg.go.dev/github.com/anthropics/anthropic-sdk-go/v2">anthropic</a>.<a href="https://pkg.go.dev/github.com/anthropics/anthropic-sdk-go/v2#BetaMessageIterationUsage">BetaMessageIterationUsage</a>
- <a href="https://pkg.go.dev/github.com/anthropics/anthropic-sdk-go/v2">anthropic</a>.<a href="https://pkg.go.dev/github.com/anthropics/anthropic-sdk-go/v2#BetaMessageTokensCount">BetaMessageTokensCount</a>
- <a href="https://pkg.go.dev/github.com/anthropics/anthropic-sdk-go/v2">anthropic</a>.<a href="https://pkg.go.dev/github.com/anthropics/anthropic-sdk-go/v2#BetaModelContextWindowExceededStopDetails">BetaModelContextWindowExceededStopDetails</a>
- <a href="https://pkg.go.dev/github.com/anthropics/anthropic-sdk-go/v2">anthropic</a>.<a href="https://pkg.go.dev/github.com/anthropics/anthropic-sdk-go/v2#BetaOutputTokensDetails">BetaOutputTokensDetails</a>
- <a href="https://pkg.go.dev/github.com/anthropics/anthropic-sdk-go/v2">anthropic</a>.<a href="https://pkg.go.dev/github.com/anthropics/anthropic-sdk-go/v2#BetaPauseStopDetails">BetaPauseStopDetails</a>
- <a href="https://pkg.go.dev/github.com/anthropics/anthropic-sdk-go/v2">anthropic</a>.<a href="https://pkg.go.dev/github.com/anthropics/anthropic-sdk-go/v2#BetaPlainTextSource">BetaPlainTextSource</a>
- <a href="https://pkg.go.dev/github.com/anthropics/anthropic-sdk-go/v2">anthropic</a>.<a href="https://pkg.go.dev/github.com/anthropics/anthropic-sdk-go/v2#BetaRawContentBlockDeltaUnion">BetaRawContentBlockDeltaUnion</a>
- <a href="https://pkg.go.dev/github.com/anthropics/anthropic-sdk-go/v2">anthropic</a>.<a href="https://pkg.go.dev/github.com/anthropics/anthropic-sdk-go/v2#BetaRawContentBlockDeltaEvent">BetaRawContentBlockDeltaEvent</a>
- <a href="https://pkg.go.dev/github.com/anthropics/anthropic-sdk-go/v2">anthropic</a>.<a href="https://pkg.go.dev/github.com/anthropics/anthropic-sdk-go/v2#BetaRawContentBlockStartEvent">BetaRawContentBlockStartEvent</a>
- <a href="https://pkg.go.dev/github.com/anthropics/anthropic-sdk-go/v2">anthropic</a>.<a href="https://pkg.go.dev/github.com/anthropics/anthropic-sdk-go/v2#BetaRawContentBlockStopEvent">BetaRawContentBlockStopEvent</a>
- <a href="https://pkg.go.dev/github.com/anthropics/anthropic-sdk-go/v2">anthropic</a>.<a href="https://pkg.go.dev/github.com/anthropics/anthropic-sdk-go/v2#BetaRawMessageDeltaEvent">BetaRawMessageDeltaEvent</a>
- <a href="https://pkg.go.dev/github.com/anthropics/anthropic-sdk-go/v2">anthropic</a>.<a href="https://pkg.go.dev/github.com/anthropics/anthropic-sdk-go/v2#BetaRawMessageStartEvent">BetaRawMessageStartEvent</a>
- <a href="https://pkg.go.dev/github.com/anthropics/anthropic-sdk-go/v2">anthropic</a>.<a href="https://pkg.go.dev/github.com/anthropics/anthropic-sdk-go/v2#BetaRawMessageStopEvent">BetaRawMessageStopEvent</a>
- <a href="https://pkg.go.dev/github.com/anthropics/anthropic-sdk-go/v2">anthropic</a>.<a href="https://pkg.go.dev/github.com/anthropics/anthropic-sdk-go/v2#BetaRawMessageStreamEventUnion">BetaRawMessageStreamEventUnion</a>
- <a href="https://pkg.go.dev/github.com/anthropics/anthropic-sdk-go/v2">anthropic</a>.<a href="https://pkg.go.dev/github.com/anthropics/anthropic-sdk-go/v2#BetaRedactedThinkingBlock">BetaRedactedThinkingBlock</a>
- <a href="https://pkg.go.dev/github.com/anthropics/anthropic-sdk-go/v2">anthropic</a>.<a href="https://pkg.go.dev/github.com/anthropics/anthropic-sdk-go/v2#BetaRefusalStopDetails">BetaRefusalStopDetails</a>
- <a href="https://pkg.go.dev/github.com/anthropics/anthropic-sdk-go/v2">anthropic</a>.<a href="https://pkg.go.dev/github.com/anthropics/anthropic-sdk-go/v2#BetaRefusalStopDetailsResumptionUnion">BetaRefusalStopDetailsResumptionUnion</a>
- <a href="https://pkg.go.dev/github.com/anthropics/anthropic-sdk-go/v2">anthropic</a>.<a href="https://pkg.go.dev/github.com/anthropics/anthropic-sdk-go/v2#BetaResponseTool">BetaResponseTool</a>
- <a href="https://pkg.go.dev/github.com/anthropics/anthropic-sdk-go/v2">anthropic</a>.<a href="https://pkg.go.dev/github.com/anthropics/anthropic-sdk-go/v2#BetaResponseToolAdditionBlock">BetaResponseToolAdditionBlock</a>
- <a href="https://pkg.go.dev/github.com/anthropics/anthropic-sdk-go/v2">anthropic</a>.<a href="https://pkg.go.dev/github.com/anthropics/anthropic-sdk-go/v2#BetaResponseToolChangeMCPToolReference">BetaResponseToolChangeMCPToolReference</a>
- <a href="https://pkg.go.dev/github.com/anthropics/anthropic-sdk-go/v2">anthropic</a>.<a href="https://pkg.go.dev/github.com/anthropics/anthropic-sdk-go/v2#BetaResponseToolChangeMCPToolsetReference">BetaResponseToolChangeMCPToolsetReference</a>
- <a href="https://pkg.go.dev/github.com/anthropics/anthropic-sdk-go/v2">anthropic</a>.<a href="https://pkg.go.dev/github.com/anthropics/anthropic-sdk-go/v2#BetaResponseToolChangeToolReference">BetaResponseToolChangeToolReference</a>
- <a href="https://pkg.go.dev/github.com/anthropics/anthropic-sdk-go/v2">anthropic</a>.<a href="https://pkg.go.dev/github.com/anthropics/anthropic-sdk-go/v2#BetaResponseToolInputSchema">BetaResponseToolInputSchema</a>
- <a href="https://pkg.go.dev/github.com/anthropics/anthropic-sdk-go/v2">anthropic</a>.<a href="https://pkg.go.dev/github.com/anthropics/anthropic-sdk-go/v2#BetaResponseToolRemovalBlock">BetaResponseToolRemovalBlock</a>
- <a href="https://pkg.go.dev/github.com/anthropics/anthropic-sdk-go/v2">anthropic</a>.<a href="https://pkg.go.dev/github.com/anthropics/anthropic-sdk-go/v2#BetaResponseToolUnion">BetaResponseToolUnion</a>
- <a href="https://pkg.go.dev/github.com/anthropics/anthropic-sdk-go/v2">anthropic</a>.<a href="https://pkg.go.dev/github.com/anthropics/anthropic-sdk-go/v2#BetaResumptionAvailable">BetaResumptionAvailable</a>
- <a href="https://pkg.go.dev/github.com/anthropics/anthropic-sdk-go/v2">anthropic</a>.<a href="https://pkg.go.dev/github.com/anthropics/anthropic-sdk-go/v2#BetaResumptionAvailableOnOtherModel">BetaResumptionAvailableOnOtherModel</a>
- <a href="https://pkg.go.dev/github.com/anthropics/anthropic-sdk-go/v2">anthropic</a>.<a href="https://pkg.go.dev/github.com/anthropics/anthropic-sdk-go/v2#BetaResumptionRequestChangedErrorDetails">BetaResumptionRequestChangedErrorDetails</a>
- <a href="https://pkg.go.dev/github.com/anthropics/anthropic-sdk-go/v2">anthropic</a>.<a href="https://pkg.go.dev/github.com/anthropics/anthropic-sdk-go/v2#BetaResumptionTokenCheckUnavailableErrorDetails">BetaResumptionTokenCheckUnavailableErrorDetails</a>
- <a href="https://pkg.go.dev/github.com/anthropics/anthropic-sdk-go/v2">anthropic</a>.<a href="https://pkg.go.dev/github.com/anthropics/anthropic-sdk-go/v2#BetaResumptionTokenInvalidErrorDetails">BetaResumptionTokenInvalidErrorDetails</a>
- <a href="https://pkg.go.dev/github.com/anthropics/anthropic-sdk-go/v2">anthropic</a>.<a href="https://pkg.go.dev/github.com/anthropics/anthropic-sdk-go/v2#BetaResumptionTokenRequiredErrorDetails">BetaResumptionTokenRequiredErrorDetails</a>
- <a href="https://pkg.go.dev/github.com/anthropics/anthropic-sdk-go/v2">anthropic</a>.<a href="https://pkg.go.dev/github.com/anthropics/anthropic-sdk-go/v2#BetaResumptionTokenUnusableErrorDetails">BetaResumptionTokenUnusableErrorDetails</a>
- <a href="https://pkg.go.dev/github.com/anthropics/anthropic-sdk-go/v2">anthropic</a>.<a href="https://pkg.go.dev/github.com/anthropics/anthropic-sdk-go/v2#BetaResumptionUnavailable">BetaResumptionUnavailable</a>
- <a href="https://pkg.go.dev/github.com/anthropics/anthropic-sdk-go/v2">anthropic</a>.<a href="https://pkg.go.dev/github.com/anthropics/anthropic-sdk-go/v2#BetaSchemaEnforcementFailedStopDetails">BetaSchemaEnforcementFailedStopDetails</a>
- <a href="https://pkg.go.dev/github.com/anthropics/anthropic-sdk-go/v2">anthropic</a>.<a href="https://pkg.go.dev/github.com/anthropics/anthropic-sdk-go/v2#BetaServerTimeoutStopDetails">BetaServerTimeoutStopDetails</a>
- <a href="https://pkg.go.dev/github.com/anthropics/anthropic-sdk-go/v2">anthropic</a>.<a href="https://pkg.go.dev/github.com/anthropics/anthropic-sdk-go/v2#BetaServerToolCaller">BetaServerToolCaller</a>
- <a href="https://pkg.go.dev/github.com/anthropics/anthropic-sdk-go/v2">anthropic</a>.<a href="https://pkg.go.dev/github.com/anthropics/anthropic-sdk-go/v2#BetaServerToolCaller20260120">BetaServerToolCaller20260120</a>
- <a href="https://pkg.go.dev/github.com/anthropics/anthropic-sdk-go/v2">anthropic</a>.<a href="https://pkg.go.dev/github.com/anthropics/anthropic-sdk-go/v2#BetaServerToolUsage">BetaServerToolUsage</a>
- <a href="https://pkg.go.dev/github.com/anthropics/anthropic-sdk-go/v2">anthropic</a>.<a href="https://pkg.go.dev/github.com/anthropics/anthropic-sdk-go/v2#BetaServerToolUseBlock">BetaServerToolUseBlock</a>
- <a href="https://pkg.go.dev/github.com/anthropics/anthropic-sdk-go/v2">anthropic</a>.<a href="https://pkg.go.dev/github.com/anthropics/anthropic-sdk-go/v2#BetaSignatureDelta">BetaSignatureDelta</a>
- <a href="https://pkg.go.dev/github.com/anthropics/anthropic-sdk-go/v2">anthropic</a>.<a href="https://pkg.go.dev/github.com/anthropics/anthropic-sdk-go/v2#BetaStopDetailsUnion">BetaStopDetailsUnion</a>
- <a href="https://pkg.go.dev/github.com/anthropics/anthropic-sdk-go/v2">anthropic</a>.<a href="https://pkg.go.dev/github.com/anthropics/anthropic-sdk-go/v2#BetaStopDetailsResumptionUnion">BetaStopDetailsResumptionUnion</a>
- <a href="https://pkg.go.dev/github.com/anthropics/anthropic-sdk-go/v2">anthropic</a>.<a href="https://pkg.go.dev/github.com/anthropics/anthropic-sdk-go/v2#BetaStopReason">BetaStopReason</a>
- <a href="https://pkg.go.dev/github.com/anthropics/anthropic-sdk-go/v2">anthropic</a>.<a href="https://pkg.go.dev/github.com/anthropics/anthropic-sdk-go/v2#BetaStopSequenceStopDetails">BetaStopSequenceStopDetails</a>
- <a href="https://pkg.go.dev/github.com/anthropics/anthropic-sdk-go/v2">anthropic</a>.<a href="https://pkg.go.dev/github.com/anthropics/anthropic-sdk-go/v2#BetaTextBlock">BetaTextBlock</a>
- <a href="https://pkg.go.dev/github.com/anthropics/anthropic-sdk-go/v2">anthropic</a>.<a href="https://pkg.go.dev/github.com/anthropics/anthropic-sdk-go/v2#BetaTextCitationUnion">BetaTextCitationUnion</a>
- <a href="https://pkg.go.dev/github.com/anthropics/anthropic-sdk-go/v2">anthropic</a>.<a href="https://pkg.go.dev/github.com/anthropics/anthropic-sdk-go/v2#BetaTextDelta">BetaTextDelta</a>
- <a href="https://pkg.go.dev/github.com/anthropics/anthropic-sdk-go/v2">anthropic</a>.<a href="https://pkg.go.dev/github.com/anthropics/anthropic-sdk-go/v2#BetaTextEditorCodeExecutionCreateResultBlock">BetaTextEditorCodeExecutionCreateResultBlock</a>
- <a href="https://pkg.go.dev/github.com/anthropics/anthropic-sdk-go/v2">anthropic</a>.<a href="https://pkg.go.dev/github.com/anthropics/anthropic-sdk-go/v2#BetaTextEditorCodeExecutionStrReplaceResultBlock">BetaTextEditorCodeExecutionStrReplaceResultBlock</a>
- <a href="https://pkg.go.dev/github.com/anthropics/anthropic-sdk-go/v2">anthropic</a>.<a href="https://pkg.go.dev/github.com/anthropics/anthropic-sdk-go/v2#BetaTextEditorCodeExecutionToolResultBlock">BetaTextEditorCodeExecutionToolResultBlock</a>
- <a href="https://pkg.go.dev/github.com/anthropics/anthropic-sdk-go/v2">anthropic</a>.<a href="https://pkg.go.dev/github.com/anthropics/anthropic-sdk-go/v2#BetaTextEditorCodeExecutionToolResultErrorObject">BetaTextEditorCodeExecutionToolResultErrorObject</a>
- <a href="https://pkg.go.dev/github.com/anthropics/anthropic-sdk-go/v2">anthropic</a>.<a href="https://pkg.go.dev/github.com/anthropics/anthropic-sdk-go/v2#BetaTextEditorCodeExecutionViewResultBlock">BetaTextEditorCodeExecutionViewResultBlock</a>
- <a href="https://pkg.go.dev/github.com/anthropics/anthropic-sdk-go/v2">anthropic</a>.<a href="https://pkg.go.dev/github.com/anthropics/anthropic-sdk-go/v2#BetaThinkingBlock">BetaThinkingBlock</a>
- <a href="https://pkg.go.dev/github.com/anthropics/anthropic-sdk-go/v2">anthropic</a>.<a href="https://pkg.go.dev/github.com/anthropics/anthropic-sdk-go/v2#BetaThinkingDelta">BetaThinkingDelta</a>
- <a href="https://pkg.go.dev/github.com/anthropics/anthropic-sdk-go/v2">anthropic</a>.<a href="https://pkg.go.dev/github.com/anthropics/anthropic-sdk-go/v2#BetaThinkingDroppedInputTransformation">BetaThinkingDroppedInputTransformation</a>
- <a href="https://pkg.go.dev/github.com/anthropics/anthropic-sdk-go/v2">anthropic</a>.<a href="https://pkg.go.dev/github.com/anthropics/anthropic-sdk-go/v2#BetaThinkingMismatchAllowedInputTransformation">BetaThinkingMismatchAllowedInputTransformation</a>
- <a href="https://pkg.go.dev/github.com/anthropics/anthropic-sdk-go/v2">anthropic</a>.<a href="https://pkg.go.dev/github.com/anthropics/anthropic-sdk-go/v2#BetaToolBash20241022">BetaToolBash20241022</a>
- <a href="https://pkg.go.dev/github.com/anthropics/anthropic-sdk-go/v2">anthropic</a>.<a href="https://pkg.go.dev/github.com/anthropics/anthropic-sdk-go/v2#BetaToolBash20250124">BetaToolBash20250124</a>
- <a href="https://pkg.go.dev/github.com/anthropics/anthropic-sdk-go/v2">anthropic</a>.<a href="https://pkg.go.dev/github.com/anthropics/anthropic-sdk-go/v2#BetaToolChangeToolDefinition">BetaToolChangeToolDefinition</a>
- <a href="https://pkg.go.dev/github.com/anthropics/anthropic-sdk-go/v2">anthropic</a>.<a href="https://pkg.go.dev/github.com/anthropics/anthropic-sdk-go/v2#BetaToolComputerUse20241022">BetaToolComputerUse20241022</a>
- <a href="https://pkg.go.dev/github.com/anthropics/anthropic-sdk-go/v2">anthropic</a>.<a href="https://pkg.go.dev/github.com/anthropics/anthropic-sdk-go/v2#BetaToolComputerUse20250124">BetaToolComputerUse20250124</a>
- <a href="https://pkg.go.dev/github.com/anthropics/anthropic-sdk-go/v2">anthropic</a>.<a href="https://pkg.go.dev/github.com/anthropics/anthropic-sdk-go/v2#BetaToolComputerUse20251124">BetaToolComputerUse20251124</a>
- <a href="https://pkg.go.dev/github.com/anthropics/anthropic-sdk-go/v2">anthropic</a>.<a href="https://pkg.go.dev/github.com/anthropics/anthropic-sdk-go/v2#BetaToolReferenceBlock">BetaToolReferenceBlock</a>
- <a href="https://pkg.go.dev/github.com/anthropics/anthropic-sdk-go/v2">anthropic</a>.<a href="https://pkg.go.dev/github.com/anthropics/anthropic-sdk-go/v2#BetaToolSearchToolBm25_20251119">BetaToolSearchToolBm25_20251119</a>
- <a href="https://pkg.go.dev/github.com/anthropics/anthropic-sdk-go/v2">anthropic</a>.<a href="https://pkg.go.dev/github.com/anthropics/anthropic-sdk-go/v2#BetaToolSearchToolRegex20251119">BetaToolSearchToolRegex20251119</a>
- <a href="https://pkg.go.dev/github.com/anthropics/anthropic-sdk-go/v2">anthropic</a>.<a href="https://pkg.go.dev/github.com/anthropics/anthropic-sdk-go/v2#BetaToolSearchToolResultBlock">BetaToolSearchToolResultBlock</a>
- <a href="https://pkg.go.dev/github.com/anthropics/anthropic-sdk-go/v2">anthropic</a>.<a href="https://pkg.go.dev/github.com/anthropics/anthropic-sdk-go/v2#BetaToolSearchToolResultErrorObject">BetaToolSearchToolResultErrorObject</a>
- <a href="https://pkg.go.dev/github.com/anthropics/anthropic-sdk-go/v2">anthropic</a>.<a href="https://pkg.go.dev/github.com/anthropics/anthropic-sdk-go/v2#BetaToolSearchToolSearchResultBlock">BetaToolSearchToolSearchResultBlock</a>
- <a href="https://pkg.go.dev/github.com/anthropics/anthropic-sdk-go/v2">anthropic</a>.<a href="https://pkg.go.dev/github.com/anthropics/anthropic-sdk-go/v2#BetaToolTextEditor20241022">BetaToolTextEditor20241022</a>
- <a href="https://pkg.go.dev/github.com/anthropics/anthropic-sdk-go/v2">anthropic</a>.<a href="https://pkg.go.dev/github.com/anthropics/anthropic-sdk-go/v2#BetaToolTextEditor20250124">BetaToolTextEditor20250124</a>
- <a href="https://pkg.go.dev/github.com/anthropics/anthropic-sdk-go/v2">anthropic</a>.<a href="https://pkg.go.dev/github.com/anthropics/anthropic-sdk-go/v2#BetaToolTextEditor20250429">BetaToolTextEditor20250429</a>
- <a href="https://pkg.go.dev/github.com/anthropics/anthropic-sdk-go/v2">anthropic</a>.<a href="https://pkg.go.dev/github.com/anthropics/anthropic-sdk-go/v2#BetaToolTextEditor20250728">BetaToolTextEditor20250728</a>
- <a href="https://pkg.go.dev/github.com/anthropics/anthropic-sdk-go/v2">anthropic</a>.<a href="https://pkg.go.dev/github.com/anthropics/anthropic-sdk-go/v2#BetaToolUseBlock">BetaToolUseBlock</a>
- <a href="https://pkg.go.dev/github.com/anthropics/anthropic-sdk-go/v2">anthropic</a>.<a href="https://pkg.go.dev/github.com/anthropics/anthropic-sdk-go/v2#BetaToolUseCallerUnion">BetaToolUseCallerUnion</a>
- <a href="https://pkg.go.dev/github.com/anthropics/anthropic-sdk-go/v2">anthropic</a>.<a href="https://pkg.go.dev/github.com/anthropics/anthropic-sdk-go/v2#BetaToolUseStopDetails">BetaToolUseStopDetails</a>
- <a href="https://pkg.go.dev/github.com/anthropics/anthropic-sdk-go/v2">anthropic</a>.<a href="https://pkg.go.dev/github.com/anthropics/anthropic-sdk-go/v2#BetaToolsetToolUseBlockUnion">BetaToolsetToolUseBlockUnion</a>
- <a href="https://pkg.go.dev/github.com/anthropics/anthropic-sdk-go/v2">anthropic</a>.<a href="https://pkg.go.dev/github.com/anthropics/anthropic-sdk-go/v2#BetaUsage">BetaUsage</a>
- <a href="https://pkg.go.dev/github.com/anthropics/anthropic-sdk-go/v2">anthropic</a>.<a href="https://pkg.go.dev/github.com/anthropics/anthropic-sdk-go/v2#BetaUserLocation">BetaUserLocation</a>
- <a href="https://pkg.go.dev/github.com/anthropics/anthropic-sdk-go/v2">anthropic</a>.<a href="https://pkg.go.dev/github.com/anthropics/anthropic-sdk-go/v2#BetaWaitTool20261101">BetaWaitTool20261101</a>
- <a href="https://pkg.go.dev/github.com/anthropics/anthropic-sdk-go/v2">anthropic</a>.<a href="https://pkg.go.dev/github.com/anthropics/anthropic-sdk-go/v2#BetaWebFetchBlock">BetaWebFetchBlock</a>
- <a href="https://pkg.go.dev/github.com/anthropics/anthropic-sdk-go/v2">anthropic</a>.<a href="https://pkg.go.dev/github.com/anthropics/anthropic-sdk-go/v2#BetaWebFetchTool20250910">BetaWebFetchTool20250910</a>
- <a href="https://pkg.go.dev/github.com/anthropics/anthropic-sdk-go/v2">anthropic</a>.<a href="https://pkg.go.dev/github.com/anthropics/anthropic-sdk-go/v2#BetaWebFetchTool20260209">BetaWebFetchTool20260209</a>
- <a href="https://pkg.go.dev/github.com/anthropics/anthropic-sdk-go/v2">anthropic</a>.<a href="https://pkg.go.dev/github.com/anthropics/anthropic-sdk-go/v2#BetaWebFetchTool20260309">BetaWebFetchTool20260309</a>
- <a href="https://pkg.go.dev/github.com/anthropics/anthropic-sdk-go/v2">anthropic</a>.<a href="https://pkg.go.dev/github.com/anthropics/anthropic-sdk-go/v2#BetaWebFetchTool20260318">BetaWebFetchTool20260318</a>
- <a href="https://pkg.go.dev/github.com/anthropics/anthropic-sdk-go/v2">anthropic</a>.<a href="https://pkg.go.dev/github.com/anthropics/anthropic-sdk-go/v2#BetaWebFetchToolResultBlock">BetaWebFetchToolResultBlock</a>
- <a href="https://pkg.go.dev/github.com/anthropics/anthropic-sdk-go/v2">anthropic</a>.<a href="https://pkg.go.dev/github.com/anthropics/anthropic-sdk-go/v2#BetaWebFetchToolResultErrorBlock">BetaWebFetchToolResultErrorBlock</a>
- <a href="https://pkg.go.dev/github.com/anthropics/anthropic-sdk-go/v2">anthropic</a>.<a href="https://pkg.go.dev/github.com/anthropics/anthropic-sdk-go/v2#BetaWebFetchToolResultErrorCode">BetaWebFetchToolResultErrorCode</a>
- <a href="https://pkg.go.dev/github.com/anthropics/anthropic-sdk-go/v2">anthropic</a>.<a href="https://pkg.go.dev/github.com/anthropics/anthropic-sdk-go/v2#BetaWebFetchURLSourceAll">BetaWebFetchURLSourceAll</a>
- <a href="https://pkg.go.dev/github.com/anthropics/anthropic-sdk-go/v2">anthropic</a>.<a href="https://pkg.go.dev/github.com/anthropics/anthropic-sdk-go/v2#BetaWebFetchURLSourceExcept">BetaWebFetchURLSourceExcept</a>
- <a href="https://pkg.go.dev/github.com/anthropics/anthropic-sdk-go/v2">anthropic</a>.<a href="https://pkg.go.dev/github.com/anthropics/anthropic-sdk-go/v2#BetaWebFetchURLSourceNone">BetaWebFetchURLSourceNone</a>
- <a href="https://pkg.go.dev/github.com/anthropics/anthropic-sdk-go/v2">anthropic</a>.<a href="https://pkg.go.dev/github.com/anthropics/anthropic-sdk-go/v2#BetaWebFetchURLSourceOnly">BetaWebFetchURLSourceOnly</a>
- <a href="https://pkg.go.dev/github.com/anthropics/anthropic-sdk-go/v2">anthropic</a>.<a href="https://pkg.go.dev/github.com/anthropics/anthropic-sdk-go/v2#BetaWebFetchURLSourceToolReference">BetaWebFetchURLSourceToolReference</a>
- <a href="https://pkg.go.dev/github.com/anthropics/anthropic-sdk-go/v2">anthropic</a>.<a href="https://pkg.go.dev/github.com/anthropics/anthropic-sdk-go/v2#BetaWebFetchURLSources">BetaWebFetchURLSources</a>
- <a href="https://pkg.go.dev/github.com/anthropics/anthropic-sdk-go/v2">anthropic</a>.<a href="https://pkg.go.dev/github.com/anthropics/anthropic-sdk-go/v2#BetaWebSearchResultBlock">BetaWebSearchResultBlock</a>
- <a href="https://pkg.go.dev/github.com/anthropics/anthropic-sdk-go/v2">anthropic</a>.<a href="https://pkg.go.dev/github.com/anthropics/anthropic-sdk-go/v2#BetaWebSearchTool20250305">BetaWebSearchTool20250305</a>
- <a href="https://pkg.go.dev/github.com/anthropics/anthropic-sdk-go/v2">anthropic</a>.<a href="https://pkg.go.dev/github.com/anthropics/anthropic-sdk-go/v2#BetaWebSearchTool20260209">BetaWebSearchTool20260209</a>
- <a href="https://pkg.go.dev/github.com/anthropics/anthropic-sdk-go/v2">anthropic</a>.<a href="https://pkg.go.dev/github.com/anthropics/anthropic-sdk-go/v2#BetaWebSearchTool20260318">BetaWebSearchTool20260318</a>
- <a href="https://pkg.go.dev/github.com/anthropics/anthropic-sdk-go/v2">anthropic</a>.<a href="https://pkg.go.dev/github.com/anthropics/anthropic-sdk-go/v2#BetaWebSearchToolResultBlock">BetaWebSearchToolResultBlock</a>
- <a href="https://pkg.go.dev/github.com/anthropics/anthropic-sdk-go/v2">anthropic</a>.<a href="https://pkg.go.dev/github.com/anthropics/anthropic-sdk-go/v2#BetaWebSearchToolResultBlockContentUnion">BetaWebSearchToolResultBlockContentUnion</a>
- <a href="https://pkg.go.dev/github.com/anthropics/anthropic-sdk-go/v2">anthropic</a>.<a href="https://pkg.go.dev/github.com/anthropics/anthropic-sdk-go/v2#BetaWebSearchToolResultErrorCode">BetaWebSearchToolResultErrorCode</a>
- <a href="https://pkg.go.dev/github.com/anthropics/anthropic-sdk-go/v2">anthropic</a>.<a href="https://pkg.go.dev/github.com/anthropics/anthropic-sdk-go/v2#BetaWebSearchToolResultErrorObject">BetaWebSearchToolResultErrorObject</a>

Methods:

- <code title="post /v1/messages">client.Beta.Messages.<a href="https://pkg.go.dev/github.com/anthropics/anthropic-sdk-go/v2#BetaMessageService.New">New</a>(ctx <a href="https://pkg.go.dev/context">context</a>.<a href="https://pkg.go.dev/context#Context">Context</a>, params <a href="https://pkg.go.dev/github.com/anthropics/anthropic-sdk-go/v2">anthropic</a>.<a href="https://pkg.go.dev/github.com/anthropics/anthropic-sdk-go/v2#BetaMessageNewParams">BetaMessageNewParams</a>) (\*<a href="https://pkg.go.dev/github.com/anthropics/anthropic-sdk-go/v2">anthropic</a>.<a href="https://pkg.go.dev/github.com/anthropics/anthropic-sdk-go/v2#BetaMessage">BetaMessage</a>, <a href="https://pkg.go.dev/builtin#error">error</a>)</code>
- <code title="post /v1/messages/count_tokens">client.Beta.Messages.<a href="https://pkg.go.dev/github.com/anthropics/anthropic-sdk-go/v2#BetaMessageService.CountTokens">CountTokens</a>(ctx <a href="https://pkg.go.dev/context">context</a>.<a href="https://pkg.go.dev/context#Context">Context</a>, params <a href="https://pkg.go.dev/github.com/anthropics/anthropic-sdk-go/v2">anthropic</a>.<a href="https://pkg.go.dev/github.com/anthropics/anthropic-sdk-go/v2#BetaMessageCountTokensParams">BetaMessageCountTokensParams</a>) (\*<a href="https://pkg.go.dev/github.com/anthropics/anthropic-sdk-go/v2">anthropic</a>.<a href="https://pkg.go.dev/github.com/anthropics/anthropic-sdk-go/v2#BetaMessageTokensCount">BetaMessageTokensCount</a>, <a href="https://pkg.go.dev/builtin#error">error</a>)</code>

### Batches

Response Types:

- <a href="https://pkg.go.dev/github.com/anthropics/anthropic-sdk-go/v2">anthropic</a>.<a href="https://pkg.go.dev/github.com/anthropics/anthropic-sdk-go/v2#BetaDeletedMessageBatch">BetaDeletedMessageBatch</a>
- <a href="https://pkg.go.dev/github.com/anthropics/anthropic-sdk-go/v2">anthropic</a>.<a href="https://pkg.go.dev/github.com/anthropics/anthropic-sdk-go/v2#BetaMessageBatch">BetaMessageBatch</a>
- <a href="https://pkg.go.dev/github.com/anthropics/anthropic-sdk-go/v2">anthropic</a>.<a href="https://pkg.go.dev/github.com/anthropics/anthropic-sdk-go/v2#BetaMessageBatchCanceledResult">BetaMessageBatchCanceledResult</a>
- <a href="https://pkg.go.dev/github.com/anthropics/anthropic-sdk-go/v2">anthropic</a>.<a href="https://pkg.go.dev/github.com/anthropics/anthropic-sdk-go/v2#BetaMessageBatchErroredResult">BetaMessageBatchErroredResult</a>
- <a href="https://pkg.go.dev/github.com/anthropics/anthropic-sdk-go/v2">anthropic</a>.<a href="https://pkg.go.dev/github.com/anthropics/anthropic-sdk-go/v2#BetaMessageBatchExpiredResult">BetaMessageBatchExpiredResult</a>
- <a href="https://pkg.go.dev/github.com/anthropics/anthropic-sdk-go/v2">anthropic</a>.<a href="https://pkg.go.dev/github.com/anthropics/anthropic-sdk-go/v2#BetaMessageBatchIndividualResponse">BetaMessageBatchIndividualResponse</a>
- <a href="https://pkg.go.dev/github.com/anthropics/anthropic-sdk-go/v2">anthropic</a>.<a href="https://pkg.go.dev/github.com/anthropics/anthropic-sdk-go/v2#BetaMessageBatchRequestCounts">BetaMessageBatchRequestCounts</a>
- <a href="https://pkg.go.dev/github.com/anthropics/anthropic-sdk-go/v2">anthropic</a>.<a href="https://pkg.go.dev/github.com/anthropics/anthropic-sdk-go/v2#BetaMessageBatchResultUnion">BetaMessageBatchResultUnion</a>
- <a href="https://pkg.go.dev/github.com/anthropics/anthropic-sdk-go/v2">anthropic</a>.<a href="https://pkg.go.dev/github.com/anthropics/anthropic-sdk-go/v2#BetaMessageBatchSucceededResult">BetaMessageBatchSucceededResult</a>

Methods:

- <code title="post /v1/messages/batches">client.Beta.Messages.Batches.<a href="https://pkg.go.dev/github.com/anthropics/anthropic-sdk-go/v2#BetaMessageBatchService.New">New</a>(ctx <a href="https://pkg.go.dev/context">context</a>.<a href="https://pkg.go.dev/context#Context">Context</a>, params <a href="https://pkg.go.dev/github.com/anthropics/anthropic-sdk-go/v2">anthropic</a>.<a href="https://pkg.go.dev/github.com/anthropics/anthropic-sdk-go/v2#BetaMessageBatchNewParams">BetaMessageBatchNewParams</a>) (\*<a href="https://pkg.go.dev/github.com/anthropics/anthropic-sdk-go/v2">anthropic</a>.<a href="https://pkg.go.dev/github.com/anthropics/anthropic-sdk-go/v2#BetaMessageBatch">BetaMessageBatch</a>, <a href="https://pkg.go.dev/builtin#error">error</a>)</code>
- <code title="get /v1/messages/batches/{message_batch_id}">client.Beta.Messages.Batches.<a href="https://pkg.go.dev/github.com/anthropics/anthropic-sdk-go/v2#BetaMessageBatchService.Get">Get</a>(ctx <a href="https://pkg.go.dev/context">context</a>.<a href="https://pkg.go.dev/context#Context">Context</a>, messageBatchID <a href="https://pkg.go.dev/builtin#string">string</a>, query <a href="https://pkg.go.dev/github.com/anthropics/anthropic-sdk-go/v2">anthropic</a>.<a href="https://pkg.go.dev/github.com/anthropics/anthropic-sdk-go/v2#BetaMessageBatchGetParams">BetaMessageBatchGetParams</a>) (\*<a href="https://pkg.go.dev/github.com/anthropics/anthropic-sdk-go/v2">anthropic</a>.<a href="https://pkg.go.dev/github.com/anthropics/anthropic-sdk-go/v2#BetaMessageBatch">BetaMessageBatch</a>, <a href="https://pkg.go.dev/builtin#error">error</a>)</code>
- <code title="get /v1/messages/batches">client.Beta.Messages.Batches.<a href="https://pkg.go.dev/github.com/anthropics/anthropic-sdk-go/v2#BetaMessageBatchService.List">List</a>(ctx <a href="https://pkg.go.dev/context">context</a>.<a href="https://pkg.go.dev/context#Context">Context</a>, params <a href="https://pkg.go.dev/github.com/anthropics/anthropic-sdk-go/v2">anthropic</a>.<a href="https://pkg.go.dev/github.com/anthropics/anthropic-sdk-go/v2#BetaMessageBatchListParams">BetaMessageBatchListParams</a>) (\*<a href="https://pkg.go.dev/github.com/anthropics/anthropic-sdk-go/v2/packages/pagination">pagination</a>.<a href="https://pkg.go.dev/github.com/anthropics/anthropic-sdk-go/v2/packages/pagination#Page">Page</a>[<a href="https://pkg.go.dev/github.com/anthropics/anthropic-sdk-go/v2">anthropic</a>.<a href="https://pkg.go.dev/github.com/anthropics/anthropic-sdk-go/v2#BetaMessageBatch">BetaMessageBatch</a>], <a href="https://pkg.go.dev/builtin#error">error</a>)</code>
- <code title="delete /v1/messages/batches/{message_batch_id}">client.Beta.Messages.Batches.<a href="https://pkg.go.dev/github.com/anthropics/anthropic-sdk-go/v2#BetaMessageBatchService.Delete">Delete</a>(ctx <a href="https://pkg.go.dev/context">context</a>.<a href="https://pkg.go.dev/context#Context">Context</a>, messageBatchID <a href="https://pkg.go.dev/builtin#string">string</a>, body <a href="https://pkg.go.dev/github.com/anthropics/anthropic-sdk-go/v2">anthropic</a>.<a href="https://pkg.go.dev/github.com/anthropics/anthropic-sdk-go/v2#BetaMessageBatchDeleteParams">BetaMessageBatchDeleteParams</a>) (\*<a href="https://pkg.go.dev/github.com/anthropics/anthropic-sdk-go/v2">anthropic</a>.<a href="https://pkg.go.dev/github.com/anthropics/anthropic-sdk-go/v2#BetaDeletedMessageBatch">BetaDeletedMessageBatch</a>, <a href="https://pkg.go.dev/builtin#error">error</a>)</code>
- <code title="post /v1/messages/batches/{message_batch_id}/cancel">client.Beta.Messages.Batches.<a href="https://pkg.go.dev/github.com/anthropics/anthropic-sdk-go/v2#BetaMessageBatchService.Cancel">Cancel</a>(ctx <a href="https://pkg.go.dev/context">context</a>.<a href="https://pkg.go.dev/context#Context">Context</a>, messageBatchID <a href="https://pkg.go.dev/builtin#string">string</a>, body <a href="https://pkg.go.dev/github.com/anthropics/anthropic-sdk-go/v2">anthropic</a>.<a href="https://pkg.go.dev/github.com/anthropics/anthropic-sdk-go/v2#BetaMessageBatchCancelParams">BetaMessageBatchCancelParams</a>) (\*<a href="https://pkg.go.dev/github.com/anthropics/anthropic-sdk-go/v2">anthropic</a>.<a href="https://pkg.go.dev/github.com/anthropics/anthropic-sdk-go/v2#BetaMessageBatch">BetaMessageBatch</a>, <a href="https://pkg.go.dev/builtin#error">error</a>)</code>
- <code title="get /v1/messages/batches/{message_batch_id}/results">client.Beta.Messages.Batches.<a href="https://pkg.go.dev/github.com/anthropics/anthropic-sdk-go/v2#BetaMessageBatchService.ResultsStreaming">ResultsStreaming</a>(ctx <a href="https://pkg.go.dev/context">context</a>.<a href="https://pkg.go.dev/context#Context">Context</a>, messageBatchID <a href="https://pkg.go.dev/builtin#string">string</a>, query <a href="https://pkg.go.dev/github.com/anthropics/anthropic-sdk-go/v2">anthropic</a>.<a href="https://pkg.go.dev/github.com/anthropics/anthropic-sdk-go/v2#BetaMessageBatchResultsParams">BetaMessageBatchResultsParams</a>) \*<a href="https://pkg.go.dev/github.com/anthropics/anthropic-sdk-go/v2/packages/jsonl">jsonl</a>.<a href="https://pkg.go.dev/github.com/anthropics/anthropic-sdk-go/v2/packages/jsonl#Stream">Stream</a>[<a href="https://pkg.go.dev/github.com/anthropics/anthropic-sdk-go/v2">anthropic</a>.<a href="https://pkg.go.dev/github.com/anthropics/anthropic-sdk-go/v2#BetaMessageBatchIndividualResponse">BetaMessageBatchIndividualResponse</a>]</code>

## Agents

Params Types:

- <a href="https://pkg.go.dev/github.com/anthropics/anthropic-sdk-go/v2">anthropic</a>.<a href="https://pkg.go.dev/github.com/anthropics/anthropic-sdk-go/v2#BetaManagedAgentsAgentToolConfigParamsUnion">BetaManagedAgentsAgentToolConfigParamsUnion</a>
- <a href="https://pkg.go.dev/github.com/anthropics/anthropic-sdk-go/v2">anthropic</a>.<a href="https://pkg.go.dev/github.com/anthropics/anthropic-sdk-go/v2#BetaManagedAgentsAgentToolsetDefaultConfigParams">BetaManagedAgentsAgentToolsetDefaultConfigParams</a>
- <a href="https://pkg.go.dev/github.com/anthropics/anthropic-sdk-go/v2">anthropic</a>.<a href="https://pkg.go.dev/github.com/anthropics/anthropic-sdk-go/v2#BetaManagedAgentsAgentToolset20260401Params">BetaManagedAgentsAgentToolset20260401Params</a>
- <a href="https://pkg.go.dev/github.com/anthropics/anthropic-sdk-go/v2">anthropic</a>.<a href="https://pkg.go.dev/github.com/anthropics/anthropic-sdk-go/v2#BetaManagedAgentsAlwaysAllowPolicyParam">BetaManagedAgentsAlwaysAllowPolicyParam</a>
- <a href="https://pkg.go.dev/github.com/anthropics/anthropic-sdk-go/v2">anthropic</a>.<a href="https://pkg.go.dev/github.com/anthropics/anthropic-sdk-go/v2#BetaManagedAgentsAlwaysAskPolicyParam">BetaManagedAgentsAlwaysAskPolicyParam</a>
- <a href="https://pkg.go.dev/github.com/anthropics/anthropic-sdk-go/v2">anthropic</a>.<a href="https://pkg.go.dev/github.com/anthropics/anthropic-sdk-go/v2#BetaManagedAgentsAnthropicSkillParams">BetaManagedAgentsAnthropicSkillParams</a>
- <a href="https://pkg.go.dev/github.com/anthropics/anthropic-sdk-go/v2">anthropic</a>.<a href="https://pkg.go.dev/github.com/anthropics/anthropic-sdk-go/v2#BetaManagedAgentsAutoPolicyParam">BetaManagedAgentsAutoPolicyParam</a>
- <a href="https://pkg.go.dev/github.com/anthropics/anthropic-sdk-go/v2">anthropic</a>.<a href="https://pkg.go.dev/github.com/anthropics/anthropic-sdk-go/v2#BetaManagedAgentsAWSRoleExecutionIdentityParams">BetaManagedAgentsAWSRoleExecutionIdentityParams</a>
- <a href="https://pkg.go.dev/github.com/anthropics/anthropic-sdk-go/v2">anthropic</a>.<a href="https://pkg.go.dev/github.com/anthropics/anthropic-sdk-go/v2#BetaManagedAgentsBashToolConfigParams">BetaManagedAgentsBashToolConfigParams</a>
- <a href="https://pkg.go.dev/github.com/anthropics/anthropic-sdk-go/v2">anthropic</a>.<a href="https://pkg.go.dev/github.com/anthropics/anthropic-sdk-go/v2#BetaManagedAgentsCustomSkillParams">BetaManagedAgentsCustomSkillParams</a>
- <a href="https://pkg.go.dev/github.com/anthropics/anthropic-sdk-go/v2">anthropic</a>.<a href="https://pkg.go.dev/github.com/anthropics/anthropic-sdk-go/v2#BetaManagedAgentsCustomToolInputSchemaParam">BetaManagedAgentsCustomToolInputSchemaParam</a>
- <a href="https://pkg.go.dev/github.com/anthropics/anthropic-sdk-go/v2">anthropic</a>.<a href="https://pkg.go.dev/github.com/anthropics/anthropic-sdk-go/v2#BetaManagedAgentsCustomToolParams">BetaManagedAgentsCustomToolParams</a>
- <a href="https://pkg.go.dev/github.com/anthropics/anthropic-sdk-go/v2">anthropic</a>.<a href="https://pkg.go.dev/github.com/anthropics/anthropic-sdk-go/v2#BetaManagedAgentsEditToolConfigParams">BetaManagedAgentsEditToolConfigParams</a>
- <a href="https://pkg.go.dev/github.com/anthropics/anthropic-sdk-go/v2">anthropic</a>.<a href="https://pkg.go.dev/github.com/anthropics/anthropic-sdk-go/v2#BetaManagedAgentsEffortHighParam">BetaManagedAgentsEffortHighParam</a>
- <a href="https://pkg.go.dev/github.com/anthropics/anthropic-sdk-go/v2">anthropic</a>.<a href="https://pkg.go.dev/github.com/anthropics/anthropic-sdk-go/v2#BetaManagedAgentsEffortLowParam">BetaManagedAgentsEffortLowParam</a>
- <a href="https://pkg.go.dev/github.com/anthropics/anthropic-sdk-go/v2">anthropic</a>.<a href="https://pkg.go.dev/github.com/anthropics/anthropic-sdk-go/v2#BetaManagedAgentsEffortMaxParam">BetaManagedAgentsEffortMaxParam</a>
- <a href="https://pkg.go.dev/github.com/anthropics/anthropic-sdk-go/v2">anthropic</a>.<a href="https://pkg.go.dev/github.com/anthropics/anthropic-sdk-go/v2#BetaManagedAgentsEffortMediumParam">BetaManagedAgentsEffortMediumParam</a>
- <a href="https://pkg.go.dev/github.com/anthropics/anthropic-sdk-go/v2">anthropic</a>.<a href="https://pkg.go.dev/github.com/anthropics/anthropic-sdk-go/v2#BetaManagedAgentsEffortXhighParam">BetaManagedAgentsEffortXhighParam</a>
- <a href="https://pkg.go.dev/github.com/anthropics/anthropic-sdk-go/v2">anthropic</a>.<a href="https://pkg.go.dev/github.com/anthropics/anthropic-sdk-go/v2#BetaManagedAgentsExecutionIdentityParamsUnion">BetaManagedAgentsExecutionIdentityParamsUnion</a>
- <a href="https://pkg.go.dev/github.com/anthropics/anthropic-sdk-go/v2">anthropic</a>.<a href="https://pkg.go.dev/github.com/anthropics/anthropic-sdk-go/v2#BetaManagedAgentsGlobToolConfigParams">BetaManagedAgentsGlobToolConfigParams</a>
- <a href="https://pkg.go.dev/github.com/anthropics/anthropic-sdk-go/v2">anthropic</a>.<a href="https://pkg.go.dev/github.com/anthropics/anthropic-sdk-go/v2#BetaManagedAgentsGrepToolConfigParams">BetaManagedAgentsGrepToolConfigParams</a>
- <a href="https://pkg.go.dev/github.com/anthropics/anthropic-sdk-go/v2">anthropic</a>.<a href="https://pkg.go.dev/github.com/anthropics/anthropic-sdk-go/v2#BetaManagedAgentsMCPToolConfigParams">BetaManagedAgentsMCPToolConfigParams</a>
- <a href="https://pkg.go.dev/github.com/anthropics/anthropic-sdk-go/v2">anthropic</a>.<a href="https://pkg.go.dev/github.com/anthropics/anthropic-sdk-go/v2#BetaManagedAgentsMCPToolsetDefaultConfigParams">BetaManagedAgentsMCPToolsetDefaultConfigParams</a>
- <a href="https://pkg.go.dev/github.com/anthropics/anthropic-sdk-go/v2">anthropic</a>.<a href="https://pkg.go.dev/github.com/anthropics/anthropic-sdk-go/v2#BetaManagedAgentsMCPToolsetParams">BetaManagedAgentsMCPToolsetParams</a>
- <a href="https://pkg.go.dev/github.com/anthropics/anthropic-sdk-go/v2">anthropic</a>.<a href="https://pkg.go.dev/github.com/anthropics/anthropic-sdk-go/v2#BetaManagedAgentsModel">BetaManagedAgentsModel</a>
- <a href="https://pkg.go.dev/github.com/anthropics/anthropic-sdk-go/v2">anthropic</a>.<a href="https://pkg.go.dev/github.com/anthropics/anthropic-sdk-go/v2#BetaManagedAgentsModelConfigParams">BetaManagedAgentsModelConfigParams</a>
- <a href="https://pkg.go.dev/github.com/anthropics/anthropic-sdk-go/v2">anthropic</a>.<a href="https://pkg.go.dev/github.com/anthropics/anthropic-sdk-go/v2#BetaManagedAgentsMultiagentAdvisorDisabledParams">BetaManagedAgentsMultiagentAdvisorDisabledParams</a>
- <a href="https://pkg.go.dev/github.com/anthropics/anthropic-sdk-go/v2">anthropic</a>.<a href="https://pkg.go.dev/github.com/anthropics/anthropic-sdk-go/v2#BetaManagedAgentsMultiagentAdvisorEnabledParams">BetaManagedAgentsMultiagentAdvisorEnabledParams</a>
- <a href="https://pkg.go.dev/github.com/anthropics/anthropic-sdk-go/v2">anthropic</a>.<a href="https://pkg.go.dev/github.com/anthropics/anthropic-sdk-go/v2#BetaManagedAgentsMultiagentAdvisorParamsUnion">BetaManagedAgentsMultiagentAdvisorParamsUnion</a>
- <a href="https://pkg.go.dev/github.com/anthropics/anthropic-sdk-go/v2">anthropic</a>.<a href="https://pkg.go.dev/github.com/anthropics/anthropic-sdk-go/v2#BetaManagedAgentsMultiagentCoordinatorParams">BetaManagedAgentsMultiagentCoordinatorParams</a>
- <a href="https://pkg.go.dev/github.com/anthropics/anthropic-sdk-go/v2">anthropic</a>.<a href="https://pkg.go.dev/github.com/anthropics/anthropic-sdk-go/v2#BetaManagedAgentsMultiagentInlineAgentsDisabledParams">BetaManagedAgentsMultiagentInlineAgentsDisabledParams</a>
- <a href="https://pkg.go.dev/github.com/anthropics/anthropic-sdk-go/v2">anthropic</a>.<a href="https://pkg.go.dev/github.com/anthropics/anthropic-sdk-go/v2#BetaManagedAgentsMultiagentInlineAgentsEnabledParams">BetaManagedAgentsMultiagentInlineAgentsEnabledParams</a>
- <a href="https://pkg.go.dev/github.com/anthropics/anthropic-sdk-go/v2">anthropic</a>.<a href="https://pkg.go.dev/github.com/anthropics/anthropic-sdk-go/v2#BetaManagedAgentsMultiagentInlineAgentsParamsUnion">BetaManagedAgentsMultiagentInlineAgentsParamsUnion</a>
- <a href="https://pkg.go.dev/github.com/anthropics/anthropic-sdk-go/v2">anthropic</a>.<a href="https://pkg.go.dev/github.com/anthropics/anthropic-sdk-go/v2#BetaManagedAgentsMultiagentPredefinedAgentParamsUnion">BetaManagedAgentsMultiagentPredefinedAgentParamsUnion</a>
- <a href="https://pkg.go.dev/github.com/anthropics/anthropic-sdk-go/v2">anthropic</a>.<a href="https://pkg.go.dev/github.com/anthropics/anthropic-sdk-go/v2#BetaManagedAgentsMultiagentSelfParams">BetaManagedAgentsMultiagentSelfParams</a>
- <a href="https://pkg.go.dev/github.com/anthropics/anthropic-sdk-go/v2">anthropic</a>.<a href="https://pkg.go.dev/github.com/anthropics/anthropic-sdk-go/v2#BetaManagedAgentsMultiagentSubagentsDisabledParams">BetaManagedAgentsMultiagentSubagentsDisabledParams</a>
- <a href="https://pkg.go.dev/github.com/anthropics/anthropic-sdk-go/v2">anthropic</a>.<a href="https://pkg.go.dev/github.com/anthropics/anthropic-sdk-go/v2#BetaManagedAgentsMultiagentSubagentsEnabledParams">BetaManagedAgentsMultiagentSubagentsEnabledParams</a>
- <a href="https://pkg.go.dev/github.com/anthropics/anthropic-sdk-go/v2">anthropic</a>.<a href="https://pkg.go.dev/github.com/anthropics/anthropic-sdk-go/v2#BetaManagedAgentsMultiagentSubagentsParamsUnion">BetaManagedAgentsMultiagentSubagentsParamsUnion</a>
- <a href="https://pkg.go.dev/github.com/anthropics/anthropic-sdk-go/v2">anthropic</a>.<a href="https://pkg.go.dev/github.com/anthropics/anthropic-sdk-go/v2#BetaManagedAgentsMultiagentWorkflowsDisabledParams">BetaManagedAgentsMultiagentWorkflowsDisabledParams</a>
- <a href="https://pkg.go.dev/github.com/anthropics/anthropic-sdk-go/v2">anthropic</a>.<a href="https://pkg.go.dev/github.com/anthropics/anthropic-sdk-go/v2#BetaManagedAgentsMultiagentWorkflowsEnabledParams">BetaManagedAgentsMultiagentWorkflowsEnabledParams</a>
- <a href="https://pkg.go.dev/github.com/anthropics/anthropic-sdk-go/v2">anthropic</a>.<a href="https://pkg.go.dev/github.com/anthropics/anthropic-sdk-go/v2#BetaManagedAgentsMultiagentWorkflowsParamsUnion">BetaManagedAgentsMultiagentWorkflowsParamsUnion</a>
- <a href="https://pkg.go.dev/github.com/anthropics/anthropic-sdk-go/v2">anthropic</a>.<a href="https://pkg.go.dev/github.com/anthropics/anthropic-sdk-go/v2#BetaManagedAgentsMultiagent20261001Params">BetaManagedAgentsMultiagent20261001Params</a>
- <a href="https://pkg.go.dev/github.com/anthropics/anthropic-sdk-go/v2">anthropic</a>.<a href="https://pkg.go.dev/github.com/anthropics/anthropic-sdk-go/v2#BetaManagedAgentsReadToolConfigParams">BetaManagedAgentsReadToolConfigParams</a>
- <a href="https://pkg.go.dev/github.com/anthropics/anthropic-sdk-go/v2">anthropic</a>.<a href="https://pkg.go.dev/github.com/anthropics/anthropic-sdk-go/v2#BetaManagedAgentsServiceAccountExecutionIdentityParams">BetaManagedAgentsServiceAccountExecutionIdentityParams</a>
- <a href="https://pkg.go.dev/github.com/anthropics/anthropic-sdk-go/v2">anthropic</a>.<a href="https://pkg.go.dev/github.com/anthropics/anthropic-sdk-go/v2#BetaManagedAgentsSkillParamsUnion">BetaManagedAgentsSkillParamsUnion</a>
- <a href="https://pkg.go.dev/github.com/anthropics/anthropic-sdk-go/v2">anthropic</a>.<a href="https://pkg.go.dev/github.com/anthropics/anthropic-sdk-go/v2#BetaManagedAgentsURLMCPServerParams">BetaManagedAgentsURLMCPServerParams</a>
- <a href="https://pkg.go.dev/github.com/anthropics/anthropic-sdk-go/v2">anthropic</a>.<a href="https://pkg.go.dev/github.com/anthropics/anthropic-sdk-go/v2#BetaManagedAgentsUserLocationParam">BetaManagedAgentsUserLocationParam</a>
- <a href="https://pkg.go.dev/github.com/anthropics/anthropic-sdk-go/v2">anthropic</a>.<a href="https://pkg.go.dev/github.com/anthropics/anthropic-sdk-go/v2#BetaManagedAgentsWebFetchToolConfigParams">BetaManagedAgentsWebFetchToolConfigParams</a>
- <a href="https://pkg.go.dev/github.com/anthropics/anthropic-sdk-go/v2">anthropic</a>.<a href="https://pkg.go.dev/github.com/anthropics/anthropic-sdk-go/v2#BetaManagedAgentsWebFetchURLSourceAllParam">BetaManagedAgentsWebFetchURLSourceAllParam</a>
- <a href="https://pkg.go.dev/github.com/anthropics/anthropic-sdk-go/v2">anthropic</a>.<a href="https://pkg.go.dev/github.com/anthropics/anthropic-sdk-go/v2#BetaManagedAgentsWebFetchURLSourceExceptParam">BetaManagedAgentsWebFetchURLSourceExceptParam</a>
- <a href="https://pkg.go.dev/github.com/anthropics/anthropic-sdk-go/v2">anthropic</a>.<a href="https://pkg.go.dev/github.com/anthropics/anthropic-sdk-go/v2#BetaManagedAgentsWebFetchURLSourceNoneParam">BetaManagedAgentsWebFetchURLSourceNoneParam</a>
- <a href="https://pkg.go.dev/github.com/anthropics/anthropic-sdk-go/v2">anthropic</a>.<a href="https://pkg.go.dev/github.com/anthropics/anthropic-sdk-go/v2#BetaManagedAgentsWebFetchURLSourceOnlyParam">BetaManagedAgentsWebFetchURLSourceOnlyParam</a>
- <a href="https://pkg.go.dev/github.com/anthropics/anthropic-sdk-go/v2">anthropic</a>.<a href="https://pkg.go.dev/github.com/anthropics/anthropic-sdk-go/v2#BetaManagedAgentsWebFetchURLSourceShorthand">BetaManagedAgentsWebFetchURLSourceShorthand</a>
- <a href="https://pkg.go.dev/github.com/anthropics/anthropic-sdk-go/v2">anthropic</a>.<a href="https://pkg.go.dev/github.com/anthropics/anthropic-sdk-go/v2#BetaManagedAgentsWebFetchURLSourceToolFilterUnionParam">BetaManagedAgentsWebFetchURLSourceToolFilterUnionParam</a>
- <a href="https://pkg.go.dev/github.com/anthropics/anthropic-sdk-go/v2">anthropic</a>.<a href="https://pkg.go.dev/github.com/anthropics/anthropic-sdk-go/v2#BetaManagedAgentsWebFetchURLSourceToolFilterParamsUnion">BetaManagedAgentsWebFetchURLSourceToolFilterParamsUnion</a>
- <a href="https://pkg.go.dev/github.com/anthropics/anthropic-sdk-go/v2">anthropic</a>.<a href="https://pkg.go.dev/github.com/anthropics/anthropic-sdk-go/v2#BetaManagedAgentsWebFetchURLSourceToolReferenceParam">BetaManagedAgentsWebFetchURLSourceToolReferenceParam</a>
- <a href="https://pkg.go.dev/github.com/anthropics/anthropic-sdk-go/v2">anthropic</a>.<a href="https://pkg.go.dev/github.com/anthropics/anthropic-sdk-go/v2#BetaManagedAgentsWebFetchURLSourceUserInputUnionParam">BetaManagedAgentsWebFetchURLSourceUserInputUnionParam</a>
- <a href="https://pkg.go.dev/github.com/anthropics/anthropic-sdk-go/v2">anthropic</a>.<a href="https://pkg.go.dev/github.com/anthropics/anthropic-sdk-go/v2#BetaManagedAgentsWebFetchURLSourceUserInputParamsUnion">BetaManagedAgentsWebFetchURLSourceUserInputParamsUnion</a>
- <a href="https://pkg.go.dev/github.com/anthropics/anthropic-sdk-go/v2">anthropic</a>.<a href="https://pkg.go.dev/github.com/anthropics/anthropic-sdk-go/v2#BetaManagedAgentsWebFetchURLSourcesParams">BetaManagedAgentsWebFetchURLSourcesParams</a>
- <a href="https://pkg.go.dev/github.com/anthropics/anthropic-sdk-go/v2">anthropic</a>.<a href="https://pkg.go.dev/github.com/anthropics/anthropic-sdk-go/v2#BetaManagedAgentsWebSearchToolConfigParams">BetaManagedAgentsWebSearchToolConfigParams</a>
- <a href="https://pkg.go.dev/github.com/anthropics/anthropic-sdk-go/v2">anthropic</a>.<a href="https://pkg.go.dev/github.com/anthropics/anthropic-sdk-go/v2#BetaManagedAgentsWriteToolConfigParams">BetaManagedAgentsWriteToolConfigParams</a>

Response Types:

- <a href="https://pkg.go.dev/github.com/anthropics/anthropic-sdk-go/v2">anthropic</a>.<a href="https://pkg.go.dev/github.com/anthropics/anthropic-sdk-go/v2#BetaManagedAgentsAdvisor">BetaManagedAgentsAdvisor</a>
- <a href="https://pkg.go.dev/github.com/anthropics/anthropic-sdk-go/v2">anthropic</a>.<a href="https://pkg.go.dev/github.com/anthropics/anthropic-sdk-go/v2#BetaManagedAgentsAgent">BetaManagedAgentsAgent</a>
- <a href="https://pkg.go.dev/github.com/anthropics/anthropic-sdk-go/v2">anthropic</a>.<a href="https://pkg.go.dev/github.com/anthropics/anthropic-sdk-go/v2#BetaManagedAgentsAgentReference">BetaManagedAgentsAgentReference</a>
- <a href="https://pkg.go.dev/github.com/anthropics/anthropic-sdk-go/v2">anthropic</a>.<a href="https://pkg.go.dev/github.com/anthropics/anthropic-sdk-go/v2#BetaManagedAgentsAgentToolConfigUnion">BetaManagedAgentsAgentToolConfigUnion</a>
- <a href="https://pkg.go.dev/github.com/anthropics/anthropic-sdk-go/v2">anthropic</a>.<a href="https://pkg.go.dev/github.com/anthropics/anthropic-sdk-go/v2#BetaManagedAgentsAgentToolsetDefaultConfig">BetaManagedAgentsAgentToolsetDefaultConfig</a>
- <a href="https://pkg.go.dev/github.com/anthropics/anthropic-sdk-go/v2">anthropic</a>.<a href="https://pkg.go.dev/github.com/anthropics/anthropic-sdk-go/v2#BetaManagedAgentsAgentToolset20260401">BetaManagedAgentsAgentToolset20260401</a>
- <a href="https://pkg.go.dev/github.com/anthropics/anthropic-sdk-go/v2">anthropic</a>.<a href="https://pkg.go.dev/github.com/anthropics/anthropic-sdk-go/v2#BetaManagedAgentsAgentToolset20260401BashInput">BetaManagedAgentsAgentToolset20260401BashInput</a>
- <a href="https://pkg.go.dev/github.com/anthropics/anthropic-sdk-go/v2">anthropic</a>.<a href="https://pkg.go.dev/github.com/anthropics/anthropic-sdk-go/v2#BetaManagedAgentsAgentToolset20260401EditInput">BetaManagedAgentsAgentToolset20260401EditInput</a>
- <a href="https://pkg.go.dev/github.com/anthropics/anthropic-sdk-go/v2">anthropic</a>.<a href="https://pkg.go.dev/github.com/anthropics/anthropic-sdk-go/v2#BetaManagedAgentsAgentToolset20260401GlobInput">BetaManagedAgentsAgentToolset20260401GlobInput</a>
- <a href="https://pkg.go.dev/github.com/anthropics/anthropic-sdk-go/v2">anthropic</a>.<a href="https://pkg.go.dev/github.com/anthropics/anthropic-sdk-go/v2#BetaManagedAgentsAgentToolset20260401GrepInput">BetaManagedAgentsAgentToolset20260401GrepInput</a>
- <a href="https://pkg.go.dev/github.com/anthropics/anthropic-sdk-go/v2">anthropic</a>.<a href="https://pkg.go.dev/github.com/anthropics/anthropic-sdk-go/v2#BetaManagedAgentsAgentToolset20260401ReadInput">BetaManagedAgentsAgentToolset20260401ReadInput</a>
- <a href="https://pkg.go.dev/github.com/anthropics/anthropic-sdk-go/v2">anthropic</a>.<a href="https://pkg.go.dev/github.com/anthropics/anthropic-sdk-go/v2#BetaManagedAgentsAgentToolset20260401WriteInput">BetaManagedAgentsAgentToolset20260401WriteInput</a>
- <a href="https://pkg.go.dev/github.com/anthropics/anthropic-sdk-go/v2">anthropic</a>.<a href="https://pkg.go.dev/github.com/anthropics/anthropic-sdk-go/v2#BetaManagedAgentsAlwaysAllowPolicy">BetaManagedAgentsAlwaysAllowPolicy</a>
- <a href="https://pkg.go.dev/github.com/anthropics/anthropic-sdk-go/v2">anthropic</a>.<a href="https://pkg.go.dev/github.com/anthropics/anthropic-sdk-go/v2#BetaManagedAgentsAlwaysAskPolicy">BetaManagedAgentsAlwaysAskPolicy</a>
- <a href="https://pkg.go.dev/github.com/anthropics/anthropic-sdk-go/v2">anthropic</a>.<a href="https://pkg.go.dev/github.com/anthropics/anthropic-sdk-go/v2#BetaManagedAgentsAnthropicSkill">BetaManagedAgentsAnthropicSkill</a>
- <a href="https://pkg.go.dev/github.com/anthropics/anthropic-sdk-go/v2">anthropic</a>.<a href="https://pkg.go.dev/github.com/anthropics/anthropic-sdk-go/v2#BetaManagedAgentsAutoPolicy">BetaManagedAgentsAutoPolicy</a>
- <a href="https://pkg.go.dev/github.com/anthropics/anthropic-sdk-go/v2">anthropic</a>.<a href="https://pkg.go.dev/github.com/anthropics/anthropic-sdk-go/v2#BetaManagedAgentsAWSRoleExecutionIdentity">BetaManagedAgentsAWSRoleExecutionIdentity</a>
- <a href="https://pkg.go.dev/github.com/anthropics/anthropic-sdk-go/v2">anthropic</a>.<a href="https://pkg.go.dev/github.com/anthropics/anthropic-sdk-go/v2#BetaManagedAgentsBashToolConfig">BetaManagedAgentsBashToolConfig</a>
- <a href="https://pkg.go.dev/github.com/anthropics/anthropic-sdk-go/v2">anthropic</a>.<a href="https://pkg.go.dev/github.com/anthropics/anthropic-sdk-go/v2#BetaManagedAgentsCustomSkill">BetaManagedAgentsCustomSkill</a>
- <a href="https://pkg.go.dev/github.com/anthropics/anthropic-sdk-go/v2">anthropic</a>.<a href="https://pkg.go.dev/github.com/anthropics/anthropic-sdk-go/v2#BetaManagedAgentsCustomTool">BetaManagedAgentsCustomTool</a>
- <a href="https://pkg.go.dev/github.com/anthropics/anthropic-sdk-go/v2">anthropic</a>.<a href="https://pkg.go.dev/github.com/anthropics/anthropic-sdk-go/v2#BetaManagedAgentsCustomToolInputSchema">BetaManagedAgentsCustomToolInputSchema</a>
- <a href="https://pkg.go.dev/github.com/anthropics/anthropic-sdk-go/v2">anthropic</a>.<a href="https://pkg.go.dev/github.com/anthropics/anthropic-sdk-go/v2#BetaManagedAgentsEditToolConfig">BetaManagedAgentsEditToolConfig</a>
- <a href="https://pkg.go.dev/github.com/anthropics/anthropic-sdk-go/v2">anthropic</a>.<a href="https://pkg.go.dev/github.com/anthropics/anthropic-sdk-go/v2#BetaManagedAgentsEffortHigh">BetaManagedAgentsEffortHigh</a>
- <a href="https://pkg.go.dev/github.com/anthropics/anthropic-sdk-go/v2">anthropic</a>.<a href="https://pkg.go.dev/github.com/anthropics/anthropic-sdk-go/v2#BetaManagedAgentsEffortLow">BetaManagedAgentsEffortLow</a>
- <a href="https://pkg.go.dev/github.com/anthropics/anthropic-sdk-go/v2">anthropic</a>.<a href="https://pkg.go.dev/github.com/anthropics/anthropic-sdk-go/v2#BetaManagedAgentsEffortMax">BetaManagedAgentsEffortMax</a>
- <a href="https://pkg.go.dev/github.com/anthropics/anthropic-sdk-go/v2">anthropic</a>.<a href="https://pkg.go.dev/github.com/anthropics/anthropic-sdk-go/v2#BetaManagedAgentsEffortMedium">BetaManagedAgentsEffortMedium</a>
- <a href="https://pkg.go.dev/github.com/anthropics/anthropic-sdk-go/v2">anthropic</a>.<a href="https://pkg.go.dev/github.com/anthropics/anthropic-sdk-go/v2#BetaManagedAgentsEffortXhigh">BetaManagedAgentsEffortXhigh</a>
- <a href="https://pkg.go.dev/github.com/anthropics/anthropic-sdk-go/v2">anthropic</a>.<a href="https://pkg.go.dev/github.com/anthropics/anthropic-sdk-go/v2#BetaManagedAgentsExecutionIdentityUnion">BetaManagedAgentsExecutionIdentityUnion</a>
- <a href="https://pkg.go.dev/github.com/anthropics/anthropic-sdk-go/v2">anthropic</a>.<a href="https://pkg.go.dev/github.com/anthropics/anthropic-sdk-go/v2#BetaManagedAgentsGlobToolConfig">BetaManagedAgentsGlobToolConfig</a>
- <a href="https://pkg.go.dev/github.com/anthropics/anthropic-sdk-go/v2">anthropic</a>.<a href="https://pkg.go.dev/github.com/anthropics/anthropic-sdk-go/v2#BetaManagedAgentsGrepToolConfig">BetaManagedAgentsGrepToolConfig</a>
- <a href="https://pkg.go.dev/github.com/anthropics/anthropic-sdk-go/v2">anthropic</a>.<a href="https://pkg.go.dev/github.com/anthropics/anthropic-sdk-go/v2#BetaManagedAgentsMCPServerURLDefinition">BetaManagedAgentsMCPServerURLDefinition</a>
- <a href="https://pkg.go.dev/github.com/anthropics/anthropic-sdk-go/v2">anthropic</a>.<a href="https://pkg.go.dev/github.com/anthropics/anthropic-sdk-go/v2#BetaManagedAgentsMCPToolConfig">BetaManagedAgentsMCPToolConfig</a>
- <a href="https://pkg.go.dev/github.com/anthropics/anthropic-sdk-go/v2">anthropic</a>.<a href="https://pkg.go.dev/github.com/anthropics/anthropic-sdk-go/v2#BetaManagedAgentsMCPToolset">BetaManagedAgentsMCPToolset</a>
- <a href="https://pkg.go.dev/github.com/anthropics/anthropic-sdk-go/v2">anthropic</a>.<a href="https://pkg.go.dev/github.com/anthropics/anthropic-sdk-go/v2#BetaManagedAgentsMCPToolsetDefaultConfig">BetaManagedAgentsMCPToolsetDefaultConfig</a>
- <a href="https://pkg.go.dev/github.com/anthropics/anthropic-sdk-go/v2">anthropic</a>.<a href="https://pkg.go.dev/github.com/anthropics/anthropic-sdk-go/v2#BetaManagedAgentsModel">BetaManagedAgentsModel</a>
- <a href="https://pkg.go.dev/github.com/anthropics/anthropic-sdk-go/v2">anthropic</a>.<a href="https://pkg.go.dev/github.com/anthropics/anthropic-sdk-go/v2#BetaManagedAgentsModelConfig">BetaManagedAgentsModelConfig</a>
- <a href="https://pkg.go.dev/github.com/anthropics/anthropic-sdk-go/v2">anthropic</a>.<a href="https://pkg.go.dev/github.com/anthropics/anthropic-sdk-go/v2#BetaManagedAgentsMultiagentAdvisorUnion">BetaManagedAgentsMultiagentAdvisorUnion</a>
- <a href="https://pkg.go.dev/github.com/anthropics/anthropic-sdk-go/v2">anthropic</a>.<a href="https://pkg.go.dev/github.com/anthropics/anthropic-sdk-go/v2#BetaManagedAgentsMultiagentAdvisorDisabled">BetaManagedAgentsMultiagentAdvisorDisabled</a>
- <a href="https://pkg.go.dev/github.com/anthropics/anthropic-sdk-go/v2">anthropic</a>.<a href="https://pkg.go.dev/github.com/anthropics/anthropic-sdk-go/v2#BetaManagedAgentsMultiagentAdvisorEnabled">BetaManagedAgentsMultiagentAdvisorEnabled</a>
- <a href="https://pkg.go.dev/github.com/anthropics/anthropic-sdk-go/v2">anthropic</a>.<a href="https://pkg.go.dev/github.com/anthropics/anthropic-sdk-go/v2#BetaManagedAgentsMultiagentCoordinator">BetaManagedAgentsMultiagentCoordinator</a>
- <a href="https://pkg.go.dev/github.com/anthropics/anthropic-sdk-go/v2">anthropic</a>.<a href="https://pkg.go.dev/github.com/anthropics/anthropic-sdk-go/v2#BetaManagedAgentsMultiagentInlineAgentsUnion">BetaManagedAgentsMultiagentInlineAgentsUnion</a>
- <a href="https://pkg.go.dev/github.com/anthropics/anthropic-sdk-go/v2">anthropic</a>.<a href="https://pkg.go.dev/github.com/anthropics/anthropic-sdk-go/v2#BetaManagedAgentsMultiagentInlineAgentsDisabled">BetaManagedAgentsMultiagentInlineAgentsDisabled</a>
- <a href="https://pkg.go.dev/github.com/anthropics/anthropic-sdk-go/v2">anthropic</a>.<a href="https://pkg.go.dev/github.com/anthropics/anthropic-sdk-go/v2#BetaManagedAgentsMultiagentInlineAgentsEnabled">BetaManagedAgentsMultiagentInlineAgentsEnabled</a>
- <a href="https://pkg.go.dev/github.com/anthropics/anthropic-sdk-go/v2">anthropic</a>.<a href="https://pkg.go.dev/github.com/anthropics/anthropic-sdk-go/v2#BetaManagedAgentsMultiagentSubagentsUnion">BetaManagedAgentsMultiagentSubagentsUnion</a>
- <a href="https://pkg.go.dev/github.com/anthropics/anthropic-sdk-go/v2">anthropic</a>.<a href="https://pkg.go.dev/github.com/anthropics/anthropic-sdk-go/v2#BetaManagedAgentsMultiagentSubagentsDisabled">BetaManagedAgentsMultiagentSubagentsDisabled</a>
- <a href="https://pkg.go.dev/github.com/anthropics/anthropic-sdk-go/v2">anthropic</a>.<a href="https://pkg.go.dev/github.com/anthropics/anthropic-sdk-go/v2#BetaManagedAgentsMultiagentSubagentsEnabled">BetaManagedAgentsMultiagentSubagentsEnabled</a>
- <a href="https://pkg.go.dev/github.com/anthropics/anthropic-sdk-go/v2">anthropic</a>.<a href="https://pkg.go.dev/github.com/anthropics/anthropic-sdk-go/v2#BetaManagedAgentsMultiagentWorkflowsUnion">BetaManagedAgentsMultiagentWorkflowsUnion</a>
- <a href="https://pkg.go.dev/github.com/anthropics/anthropic-sdk-go/v2">anthropic</a>.<a href="https://pkg.go.dev/github.com/anthropics/anthropic-sdk-go/v2#BetaManagedAgentsMultiagentWorkflowsDisabled">BetaManagedAgentsMultiagentWorkflowsDisabled</a>
- <a href="https://pkg.go.dev/github.com/anthropics/anthropic-sdk-go/v2">anthropic</a>.<a href="https://pkg.go.dev/github.com/anthropics/anthropic-sdk-go/v2#BetaManagedAgentsMultiagentWorkflowsEnabled">BetaManagedAgentsMultiagentWorkflowsEnabled</a>
- <a href="https://pkg.go.dev/github.com/anthropics/anthropic-sdk-go/v2">anthropic</a>.<a href="https://pkg.go.dev/github.com/anthropics/anthropic-sdk-go/v2#BetaManagedAgentsMultiagent20261001">BetaManagedAgentsMultiagent20261001</a>
- <a href="https://pkg.go.dev/github.com/anthropics/anthropic-sdk-go/v2">anthropic</a>.<a href="https://pkg.go.dev/github.com/anthropics/anthropic-sdk-go/v2#BetaManagedAgentsReadToolConfig">BetaManagedAgentsReadToolConfig</a>
- <a href="https://pkg.go.dev/github.com/anthropics/anthropic-sdk-go/v2">anthropic</a>.<a href="https://pkg.go.dev/github.com/anthropics/anthropic-sdk-go/v2#BetaManagedAgentsServiceAccountExecutionIdentity">BetaManagedAgentsServiceAccountExecutionIdentity</a>
- <a href="https://pkg.go.dev/github.com/anthropics/anthropic-sdk-go/v2">anthropic</a>.<a href="https://pkg.go.dev/github.com/anthropics/anthropic-sdk-go/v2#BetaManagedAgentsSessionThreadAgent">BetaManagedAgentsSessionThreadAgent</a>
- <a href="https://pkg.go.dev/github.com/anthropics/anthropic-sdk-go/v2">anthropic</a>.<a href="https://pkg.go.dev/github.com/anthropics/anthropic-sdk-go/v2#BetaManagedAgentsUserLocation">BetaManagedAgentsUserLocation</a>
- <a href="https://pkg.go.dev/github.com/anthropics/anthropic-sdk-go/v2">anthropic</a>.<a href="https://pkg.go.dev/github.com/anthropics/anthropic-sdk-go/v2#BetaManagedAgentsWebFetchToolConfig">BetaManagedAgentsWebFetchToolConfig</a>
- <a href="https://pkg.go.dev/github.com/anthropics/anthropic-sdk-go/v2">anthropic</a>.<a href="https://pkg.go.dev/github.com/anthropics/anthropic-sdk-go/v2#BetaManagedAgentsWebFetchURLSourceAll">BetaManagedAgentsWebFetchURLSourceAll</a>
- <a href="https://pkg.go.dev/github.com/anthropics/anthropic-sdk-go/v2">anthropic</a>.<a href="https://pkg.go.dev/github.com/anthropics/anthropic-sdk-go/v2#BetaManagedAgentsWebFetchURLSourceExcept">BetaManagedAgentsWebFetchURLSourceExcept</a>
- <a href="https://pkg.go.dev/github.com/anthropics/anthropic-sdk-go/v2">anthropic</a>.<a href="https://pkg.go.dev/github.com/anthropics/anthropic-sdk-go/v2#BetaManagedAgentsWebFetchURLSourceNone">BetaManagedAgentsWebFetchURLSourceNone</a>
- <a href="https://pkg.go.dev/github.com/anthropics/anthropic-sdk-go/v2">anthropic</a>.<a href="https://pkg.go.dev/github.com/anthropics/anthropic-sdk-go/v2#BetaManagedAgentsWebFetchURLSourceOnly">BetaManagedAgentsWebFetchURLSourceOnly</a>
- <a href="https://pkg.go.dev/github.com/anthropics/anthropic-sdk-go/v2">anthropic</a>.<a href="https://pkg.go.dev/github.com/anthropics/anthropic-sdk-go/v2#BetaManagedAgentsWebFetchURLSourceToolFilterUnion">BetaManagedAgentsWebFetchURLSourceToolFilterUnion</a>
- <a href="https://pkg.go.dev/github.com/anthropics/anthropic-sdk-go/v2">anthropic</a>.<a href="https://pkg.go.dev/github.com/anthropics/anthropic-sdk-go/v2#BetaManagedAgentsWebFetchURLSourceToolReference">BetaManagedAgentsWebFetchURLSourceToolReference</a>
- <a href="https://pkg.go.dev/github.com/anthropics/anthropic-sdk-go/v2">anthropic</a>.<a href="https://pkg.go.dev/github.com/anthropics/anthropic-sdk-go/v2#BetaManagedAgentsWebFetchURLSourceUserInputUnion">BetaManagedAgentsWebFetchURLSourceUserInputUnion</a>
- <a href="https://pkg.go.dev/github.com/anthropics/anthropic-sdk-go/v2">anthropic</a>.<a href="https://pkg.go.dev/github.com/anthropics/anthropic-sdk-go/v2#BetaManagedAgentsWebFetchURLSources">BetaManagedAgentsWebFetchURLSources</a>
- <a href="https://pkg.go.dev/github.com/anthropics/anthropic-sdk-go/v2">anthropic</a>.<a href="https://pkg.go.dev/github.com/anthropics/anthropic-sdk-go/v2#BetaManagedAgentsWebSearchToolConfig">BetaManagedAgentsWebSearchToolConfig</a>
- <a href="https://pkg.go.dev/github.com/anthropics/anthropic-sdk-go/v2">anthropic</a>.<a href="https://pkg.go.dev/github.com/anthropics/anthropic-sdk-go/v2#BetaManagedAgentsWriteToolConfig">BetaManagedAgentsWriteToolConfig</a>

Methods:

- <code title="post /v1/agents">client.Beta.Agents.<a href="https://pkg.go.dev/github.com/anthropics/anthropic-sdk-go/v2#BetaAgentService.New">New</a>(ctx <a href="https://pkg.go.dev/context">context</a>.<a href="https://pkg.go.dev/context#Context">Context</a>, params <a href="https://pkg.go.dev/github.com/anthropics/anthropic-sdk-go/v2">anthropic</a>.<a href="https://pkg.go.dev/github.com/anthropics/anthropic-sdk-go/v2#BetaAgentNewParams">BetaAgentNewParams</a>) (\*<a href="https://pkg.go.dev/github.com/anthropics/anthropic-sdk-go/v2">anthropic</a>.<a href="https://pkg.go.dev/github.com/anthropics/anthropic-sdk-go/v2#BetaManagedAgentsAgent">BetaManagedAgentsAgent</a>, <a href="https://pkg.go.dev/builtin#error">error</a>)</code>
- <code title="get /v1/agents/{agent_id}">client.Beta.Agents.<a href="https://pkg.go.dev/github.com/anthropics/anthropic-sdk-go/v2#BetaAgentService.Get">Get</a>(ctx <a href="https://pkg.go.dev/context">context</a>.<a href="https://pkg.go.dev/context#Context">Context</a>, agentID <a href="https://pkg.go.dev/builtin#string">string</a>, params <a href="https://pkg.go.dev/github.com/anthropics/anthropic-sdk-go/v2">anthropic</a>.<a href="https://pkg.go.dev/github.com/anthropics/anthropic-sdk-go/v2#BetaAgentGetParams">BetaAgentGetParams</a>) (\*<a href="https://pkg.go.dev/github.com/anthropics/anthropic-sdk-go/v2">anthropic</a>.<a href="https://pkg.go.dev/github.com/anthropics/anthropic-sdk-go/v2#BetaManagedAgentsAgent">BetaManagedAgentsAgent</a>, <a href="https://pkg.go.dev/builtin#error">error</a>)</code>
- <code title="post /v1/agents/{agent_id}">client.Beta.Agents.<a href="https://pkg.go.dev/github.com/anthropics/anthropic-sdk-go/v2#BetaAgentService.Update">Update</a>(ctx <a href="https://pkg.go.dev/context">context</a>.<a href="https://pkg.go.dev/context#Context">Context</a>, agentID <a href="https://pkg.go.dev/builtin#string">string</a>, params <a href="https://pkg.go.dev/github.com/anthropics/anthropic-sdk-go/v2">anthropic</a>.<a href="https://pkg.go.dev/github.com/anthropics/anthropic-sdk-go/v2#BetaAgentUpdateParams">BetaAgentUpdateParams</a>) (\*<a href="https://pkg.go.dev/github.com/anthropics/anthropic-sdk-go/v2">anthropic</a>.<a href="https://pkg.go.dev/github.com/anthropics/anthropic-sdk-go/v2#BetaManagedAgentsAgent">BetaManagedAgentsAgent</a>, <a href="https://pkg.go.dev/builtin#error">error</a>)</code>
- <code title="get /v1/agents">client.Beta.Agents.<a href="https://pkg.go.dev/github.com/anthropics/anthropic-sdk-go/v2#BetaAgentService.List">List</a>(ctx <a href="https://pkg.go.dev/context">context</a>.<a href="https://pkg.go.dev/context#Context">Context</a>, params <a href="https://pkg.go.dev/github.com/anthropics/anthropic-sdk-go/v2">anthropic</a>.<a href="https://pkg.go.dev/github.com/anthropics/anthropic-sdk-go/v2#BetaAgentListParams">BetaAgentListParams</a>) (\*<a href="https://pkg.go.dev/github.com/anthropics/anthropic-sdk-go/v2/packages/pagination">pagination</a>.<a href="https://pkg.go.dev/github.com/anthropics/anthropic-sdk-go/v2/packages/pagination#PageCursor">PageCursor</a>[<a href="https://pkg.go.dev/github.com/anthropics/anthropic-sdk-go/v2">anthropic</a>.<a href="https://pkg.go.dev/github.com/anthropics/anthropic-sdk-go/v2#BetaManagedAgentsAgent">BetaManagedAgentsAgent</a>], <a href="https://pkg.go.dev/builtin#error">error</a>)</code>
- <code title="post /v1/agents/{agent_id}/archive">client.Beta.Agents.<a href="https://pkg.go.dev/github.com/anthropics/anthropic-sdk-go/v2#BetaAgentService.Archive">Archive</a>(ctx <a href="https://pkg.go.dev/context">context</a>.<a href="https://pkg.go.dev/context#Context">Context</a>, agentID <a href="https://pkg.go.dev/builtin#string">string</a>, body <a href="https://pkg.go.dev/github.com/anthropics/anthropic-sdk-go/v2">anthropic</a>.<a href="https://pkg.go.dev/github.com/anthropics/anthropic-sdk-go/v2#BetaAgentArchiveParams">BetaAgentArchiveParams</a>) (\*<a href="https://pkg.go.dev/github.com/anthropics/anthropic-sdk-go/v2">anthropic</a>.<a href="https://pkg.go.dev/github.com/anthropics/anthropic-sdk-go/v2#BetaManagedAgentsAgent">BetaManagedAgentsAgent</a>, <a href="https://pkg.go.dev/builtin#error">error</a>)</code>

### Versions

Methods:

- <code title="get /v1/agents/{agent_id}/versions">client.Beta.Agents.Versions.<a href="https://pkg.go.dev/github.com/anthropics/anthropic-sdk-go/v2#BetaAgentVersionService.List">List</a>(ctx <a href="https://pkg.go.dev/context">context</a>.<a href="https://pkg.go.dev/context#Context">Context</a>, agentID <a href="https://pkg.go.dev/builtin#string">string</a>, params <a href="https://pkg.go.dev/github.com/anthropics/anthropic-sdk-go/v2">anthropic</a>.<a href="https://pkg.go.dev/github.com/anthropics/anthropic-sdk-go/v2#BetaAgentVersionListParams">BetaAgentVersionListParams</a>) (\*<a href="https://pkg.go.dev/github.com/anthropics/anthropic-sdk-go/v2/packages/pagination">pagination</a>.<a href="https://pkg.go.dev/github.com/anthropics/anthropic-sdk-go/v2/packages/pagination#PageCursor">PageCursor</a>[<a href="https://pkg.go.dev/github.com/anthropics/anthropic-sdk-go/v2">anthropic</a>.<a href="https://pkg.go.dev/github.com/anthropics/anthropic-sdk-go/v2#BetaManagedAgentsAgent">BetaManagedAgentsAgent</a>], <a href="https://pkg.go.dev/builtin#error">error</a>)</code>

## Environments

Params Types:

- <a href="https://pkg.go.dev/github.com/anthropics/anthropic-sdk-go/v2">anthropic</a>.<a href="https://pkg.go.dev/github.com/anthropics/anthropic-sdk-go/v2#BetaCloudConfigParams">BetaCloudConfigParams</a>
- <a href="https://pkg.go.dev/github.com/anthropics/anthropic-sdk-go/v2">anthropic</a>.<a href="https://pkg.go.dev/github.com/anthropics/anthropic-sdk-go/v2#BetaLimitedNetworkParams">BetaLimitedNetworkParams</a>
- <a href="https://pkg.go.dev/github.com/anthropics/anthropic-sdk-go/v2">anthropic</a>.<a href="https://pkg.go.dev/github.com/anthropics/anthropic-sdk-go/v2#BetaPackagesParams">BetaPackagesParams</a>
- <a href="https://pkg.go.dev/github.com/anthropics/anthropic-sdk-go/v2">anthropic</a>.<a href="https://pkg.go.dev/github.com/anthropics/anthropic-sdk-go/v2#BetaSelfHostedConfigParams">BetaSelfHostedConfigParams</a>
- <a href="https://pkg.go.dev/github.com/anthropics/anthropic-sdk-go/v2">anthropic</a>.<a href="https://pkg.go.dev/github.com/anthropics/anthropic-sdk-go/v2#BetaUnrestrictedNetworkParam">BetaUnrestrictedNetworkParam</a>

Response Types:

- <a href="https://pkg.go.dev/github.com/anthropics/anthropic-sdk-go/v2">anthropic</a>.<a href="https://pkg.go.dev/github.com/anthropics/anthropic-sdk-go/v2#BetaCloudConfig">BetaCloudConfig</a>
- <a href="https://pkg.go.dev/github.com/anthropics/anthropic-sdk-go/v2">anthropic</a>.<a href="https://pkg.go.dev/github.com/anthropics/anthropic-sdk-go/v2#BetaEnvironment">BetaEnvironment</a>
- <a href="https://pkg.go.dev/github.com/anthropics/anthropic-sdk-go/v2">anthropic</a>.<a href="https://pkg.go.dev/github.com/anthropics/anthropic-sdk-go/v2#BetaEnvironmentArchivedErrorDetails">BetaEnvironmentArchivedErrorDetails</a>
- <a href="https://pkg.go.dev/github.com/anthropics/anthropic-sdk-go/v2">anthropic</a>.<a href="https://pkg.go.dev/github.com/anthropics/anthropic-sdk-go/v2#BetaEnvironmentCreateDisabledErrorDetails">BetaEnvironmentCreateDisabledErrorDetails</a>
- <a href="https://pkg.go.dev/github.com/anthropics/anthropic-sdk-go/v2">anthropic</a>.<a href="https://pkg.go.dev/github.com/anthropics/anthropic-sdk-go/v2#BetaEnvironmentDeleteResponse">BetaEnvironmentDeleteResponse</a>
- <a href="https://pkg.go.dev/github.com/anthropics/anthropic-sdk-go/v2">anthropic</a>.<a href="https://pkg.go.dev/github.com/anthropics/anthropic-sdk-go/v2#BetaEnvironmentNotFoundErrorDetails">BetaEnvironmentNotFoundErrorDetails</a>
- <a href="https://pkg.go.dev/github.com/anthropics/anthropic-sdk-go/v2">anthropic</a>.<a href="https://pkg.go.dev/github.com/anthropics/anthropic-sdk-go/v2#BetaEnvironmentUpdateDisabledErrorDetails">BetaEnvironmentUpdateDisabledErrorDetails</a>
- <a href="https://pkg.go.dev/github.com/anthropics/anthropic-sdk-go/v2">anthropic</a>.<a href="https://pkg.go.dev/github.com/anthropics/anthropic-sdk-go/v2#BetaInvalidConfigTypeChangeErrorDetails">BetaInvalidConfigTypeChangeErrorDetails</a>
- <a href="https://pkg.go.dev/github.com/anthropics/anthropic-sdk-go/v2">anthropic</a>.<a href="https://pkg.go.dev/github.com/anthropics/anthropic-sdk-go/v2#BetaInvalidMetadataErrorDetails">BetaInvalidMetadataErrorDetails</a>
- <a href="https://pkg.go.dev/github.com/anthropics/anthropic-sdk-go/v2">anthropic</a>.<a href="https://pkg.go.dev/github.com/anthropics/anthropic-sdk-go/v2#BetaLimitedNetwork">BetaLimitedNetwork</a>
- <a href="https://pkg.go.dev/github.com/anthropics/anthropic-sdk-go/v2">anthropic</a>.<a href="https://pkg.go.dev/github.com/anthropics/anthropic-sdk-go/v2#BetaPackages">BetaPackages</a>
- <a href="https://pkg.go.dev/github.com/anthropics/anthropic-sdk-go/v2">anthropic</a>.<a href="https://pkg.go.dev/github.com/anthropics/anthropic-sdk-go/v2#BetaSelfHostedConfig">BetaSelfHostedConfig</a>
- <a href="https://pkg.go.dev/github.com/anthropics/anthropic-sdk-go/v2">anthropic</a>.<a href="https://pkg.go.dev/github.com/anthropics/anthropic-sdk-go/v2#BetaUnrestrictedNetwork">BetaUnrestrictedNetwork</a>

Methods:

- <code title="post /v1/environments">client.Beta.Environments.<a href="https://pkg.go.dev/github.com/anthropics/anthropic-sdk-go/v2#BetaEnvironmentService.New">New</a>(ctx <a href="https://pkg.go.dev/context">context</a>.<a href="https://pkg.go.dev/context#Context">Context</a>, params <a href="https://pkg.go.dev/github.com/anthropics/anthropic-sdk-go/v2">anthropic</a>.<a href="https://pkg.go.dev/github.com/anthropics/anthropic-sdk-go/v2#BetaEnvironmentNewParams">BetaEnvironmentNewParams</a>) (\*<a href="https://pkg.go.dev/github.com/anthropics/anthropic-sdk-go/v2">anthropic</a>.<a href="https://pkg.go.dev/github.com/anthropics/anthropic-sdk-go/v2#BetaEnvironment">BetaEnvironment</a>, <a href="https://pkg.go.dev/builtin#error">error</a>)</code>
- <code title="get /v1/environments/{environment_id}">client.Beta.Environments.<a href="https://pkg.go.dev/github.com/anthropics/anthropic-sdk-go/v2#BetaEnvironmentService.Get">Get</a>(ctx <a href="https://pkg.go.dev/context">context</a>.<a href="https://pkg.go.dev/context#Context">Context</a>, environmentID <a href="https://pkg.go.dev/builtin#string">string</a>, query <a href="https://pkg.go.dev/github.com/anthropics/anthropic-sdk-go/v2">anthropic</a>.<a href="https://pkg.go.dev/github.com/anthropics/anthropic-sdk-go/v2#BetaEnvironmentGetParams">BetaEnvironmentGetParams</a>) (\*<a href="https://pkg.go.dev/github.com/anthropics/anthropic-sdk-go/v2">anthropic</a>.<a href="https://pkg.go.dev/github.com/anthropics/anthropic-sdk-go/v2#BetaEnvironment">BetaEnvironment</a>, <a href="https://pkg.go.dev/builtin#error">error</a>)</code>
- <code title="post /v1/environments/{environment_id}">client.Beta.Environments.<a href="https://pkg.go.dev/github.com/anthropics/anthropic-sdk-go/v2#BetaEnvironmentService.Update">Update</a>(ctx <a href="https://pkg.go.dev/context">context</a>.<a href="https://pkg.go.dev/context#Context">Context</a>, environmentID <a href="https://pkg.go.dev/builtin#string">string</a>, params <a href="https://pkg.go.dev/github.com/anthropics/anthropic-sdk-go/v2">anthropic</a>.<a href="https://pkg.go.dev/github.com/anthropics/anthropic-sdk-go/v2#BetaEnvironmentUpdateParams">BetaEnvironmentUpdateParams</a>) (\*<a href="https://pkg.go.dev/github.com/anthropics/anthropic-sdk-go/v2">anthropic</a>.<a href="https://pkg.go.dev/github.com/anthropics/anthropic-sdk-go/v2#BetaEnvironment">BetaEnvironment</a>, <a href="https://pkg.go.dev/builtin#error">error</a>)</code>
- <code title="get /v1/environments">client.Beta.Environments.<a href="https://pkg.go.dev/github.com/anthropics/anthropic-sdk-go/v2#BetaEnvironmentService.List">List</a>(ctx <a href="https://pkg.go.dev/context">context</a>.<a href="https://pkg.go.dev/context#Context">Context</a>, params <a href="https://pkg.go.dev/github.com/anthropics/anthropic-sdk-go/v2">anthropic</a>.<a href="https://pkg.go.dev/github.com/anthropics/anthropic-sdk-go/v2#BetaEnvironmentListParams">BetaEnvironmentListParams</a>) (\*<a href="https://pkg.go.dev/github.com/anthropics/anthropic-sdk-go/v2/packages/pagination">pagination</a>.<a href="https://pkg.go.dev/github.com/anthropics/anthropic-sdk-go/v2/packages/pagination#PageCursor">PageCursor</a>[<a href="https://pkg.go.dev/github.com/anthropics/anthropic-sdk-go/v2">anthropic</a>.<a href="https://pkg.go.dev/github.com/anthropics/anthropic-sdk-go/v2#BetaEnvironment">BetaEnvironment</a>], <a href="https://pkg.go.dev/builtin#error">error</a>)</code>
- <code title="delete /v1/environments/{environment_id}">client.Beta.Environments.<a href="https://pkg.go.dev/github.com/anthropics/anthropic-sdk-go/v2#BetaEnvironmentService.Delete">Delete</a>(ctx <a href="https://pkg.go.dev/context">context</a>.<a href="https://pkg.go.dev/context#Context">Context</a>, environmentID <a href="https://pkg.go.dev/builtin#string">string</a>, body <a href="https://pkg.go.dev/github.com/anthropics/anthropic-sdk-go/v2">anthropic</a>.<a href="https://pkg.go.dev/github.com/anthropics/anthropic-sdk-go/v2#BetaEnvironmentDeleteParams">BetaEnvironmentDeleteParams</a>) (\*<a href="https://pkg.go.dev/github.com/anthropics/anthropic-sdk-go/v2">anthropic</a>.<a href="https://pkg.go.dev/github.com/anthropics/anthropic-sdk-go/v2#BetaEnvironmentDeleteResponse">BetaEnvironmentDeleteResponse</a>, <a href="https://pkg.go.dev/builtin#error">error</a>)</code>
- <code title="post /v1/environments/{environment_id}/archive">client.Beta.Environments.<a href="https://pkg.go.dev/github.com/anthropics/anthropic-sdk-go/v2#BetaEnvironmentService.Archive">Archive</a>(ctx <a href="https://pkg.go.dev/context">context</a>.<a href="https://pkg.go.dev/context#Context">Context</a>, environmentID <a href="https://pkg.go.dev/builtin#string">string</a>, body <a href="https://pkg.go.dev/github.com/anthropics/anthropic-sdk-go/v2">anthropic</a>.<a href="https://pkg.go.dev/github.com/anthropics/anthropic-sdk-go/v2#BetaEnvironmentArchiveParams">BetaEnvironmentArchiveParams</a>) (\*<a href="https://pkg.go.dev/github.com/anthropics/anthropic-sdk-go/v2">anthropic</a>.<a href="https://pkg.go.dev/github.com/anthropics/anthropic-sdk-go/v2#BetaEnvironment">BetaEnvironment</a>, <a href="https://pkg.go.dev/builtin#error">error</a>)</code>

### Work

Params Types:

- <a href="https://pkg.go.dev/github.com/anthropics/anthropic-sdk-go/v2">anthropic</a>.<a href="https://pkg.go.dev/github.com/anthropics/anthropic-sdk-go/v2#BetaSelfHostedWorkStopRequestParam">BetaSelfHostedWorkStopRequestParam</a>
- <a href="https://pkg.go.dev/github.com/anthropics/anthropic-sdk-go/v2">anthropic</a>.<a href="https://pkg.go.dev/github.com/anthropics/anthropic-sdk-go/v2#BetaSelfHostedWorkUpdateRequestParam">BetaSelfHostedWorkUpdateRequestParam</a>

Response Types:

- <a href="https://pkg.go.dev/github.com/anthropics/anthropic-sdk-go/v2">anthropic</a>.<a href="https://pkg.go.dev/github.com/anthropics/anthropic-sdk-go/v2#BetaHeartbeatPreconditionFailedErrorDetails">BetaHeartbeatPreconditionFailedErrorDetails</a>
- <a href="https://pkg.go.dev/github.com/anthropics/anthropic-sdk-go/v2">anthropic</a>.<a href="https://pkg.go.dev/github.com/anthropics/anthropic-sdk-go/v2#BetaSelfHostedWork">BetaSelfHostedWork</a>
- <a href="https://pkg.go.dev/github.com/anthropics/anthropic-sdk-go/v2">anthropic</a>.<a href="https://pkg.go.dev/github.com/anthropics/anthropic-sdk-go/v2#BetaSelfHostedWorkHeartbeatResponse">BetaSelfHostedWorkHeartbeatResponse</a>
- <a href="https://pkg.go.dev/github.com/anthropics/anthropic-sdk-go/v2">anthropic</a>.<a href="https://pkg.go.dev/github.com/anthropics/anthropic-sdk-go/v2#BetaSelfHostedWorkListResponse">BetaSelfHostedWorkListResponse</a>
- <a href="https://pkg.go.dev/github.com/anthropics/anthropic-sdk-go/v2">anthropic</a>.<a href="https://pkg.go.dev/github.com/anthropics/anthropic-sdk-go/v2#BetaSelfHostedWorkQueueStats">BetaSelfHostedWorkQueueStats</a>
- <a href="https://pkg.go.dev/github.com/anthropics/anthropic-sdk-go/v2">anthropic</a>.<a href="https://pkg.go.dev/github.com/anthropics/anthropic-sdk-go/v2#BetaSessionWorkData">BetaSessionWorkData</a>
- <a href="https://pkg.go.dev/github.com/anthropics/anthropic-sdk-go/v2">anthropic</a>.<a href="https://pkg.go.dev/github.com/anthropics/anthropic-sdk-go/v2#BetaWorkLeaseState">BetaWorkLeaseState</a>

Methods:

- <code title="get /v1/environments/{environment_id}/work/{work_id}">client.Beta.Environments.Work.<a href="https://pkg.go.dev/github.com/anthropics/anthropic-sdk-go/v2#BetaEnvironmentWorkService.Get">Get</a>(ctx <a href="https://pkg.go.dev/context">context</a>.<a href="https://pkg.go.dev/context#Context">Context</a>, workID <a href="https://pkg.go.dev/builtin#string">string</a>, params <a href="https://pkg.go.dev/github.com/anthropics/anthropic-sdk-go/v2">anthropic</a>.<a href="https://pkg.go.dev/github.com/anthropics/anthropic-sdk-go/v2#BetaEnvironmentWorkGetParams">BetaEnvironmentWorkGetParams</a>) (\*<a href="https://pkg.go.dev/github.com/anthropics/anthropic-sdk-go/v2">anthropic</a>.<a href="https://pkg.go.dev/github.com/anthropics/anthropic-sdk-go/v2#BetaSelfHostedWork">BetaSelfHostedWork</a>, <a href="https://pkg.go.dev/builtin#error">error</a>)</code>
- <code title="post /v1/environments/{environment_id}/work/{work_id}">client.Beta.Environments.Work.<a href="https://pkg.go.dev/github.com/anthropics/anthropic-sdk-go/v2#BetaEnvironmentWorkService.Update">Update</a>(ctx <a href="https://pkg.go.dev/context">context</a>.<a href="https://pkg.go.dev/context#Context">Context</a>, workID <a href="https://pkg.go.dev/builtin#string">string</a>, params <a href="https://pkg.go.dev/github.com/anthropics/anthropic-sdk-go/v2">anthropic</a>.<a href="https://pkg.go.dev/github.com/anthropics/anthropic-sdk-go/v2#BetaEnvironmentWorkUpdateParams">BetaEnvironmentWorkUpdateParams</a>) (\*<a href="https://pkg.go.dev/github.com/anthropics/anthropic-sdk-go/v2">anthropic</a>.<a href="https://pkg.go.dev/github.com/anthropics/anthropic-sdk-go/v2#BetaSelfHostedWork">BetaSelfHostedWork</a>, <a href="https://pkg.go.dev/builtin#error">error</a>)</code>
- <code title="get /v1/environments/{environment_id}/work">client.Beta.Environments.Work.<a href="https://pkg.go.dev/github.com/anthropics/anthropic-sdk-go/v2#BetaEnvironmentWorkService.List">List</a>(ctx <a href="https://pkg.go.dev/context">context</a>.<a href="https://pkg.go.dev/context#Context">Context</a>, environmentID <a href="https://pkg.go.dev/builtin#string">string</a>, params <a href="https://pkg.go.dev/github.com/anthropics/anthropic-sdk-go/v2">anthropic</a>.<a href="https://pkg.go.dev/github.com/anthropics/anthropic-sdk-go/v2#BetaEnvironmentWorkListParams">BetaEnvironmentWorkListParams</a>) (\*<a href="https://pkg.go.dev/github.com/anthropics/anthropic-sdk-go/v2/packages/pagination">pagination</a>.<a href="https://pkg.go.dev/github.com/anthropics/anthropic-sdk-go/v2/packages/pagination#PageCursor">PageCursor</a>[<a href="https://pkg.go.dev/github.com/anthropics/anthropic-sdk-go/v2">anthropic</a>.<a href="https://pkg.go.dev/github.com/anthropics/anthropic-sdk-go/v2#BetaSelfHostedWork">BetaSelfHostedWork</a>], <a href="https://pkg.go.dev/builtin#error">error</a>)</code>
- <code title="post /v1/environments/{environment_id}/work/{work_id}/ack">client.Beta.Environments.Work.<a href="https://pkg.go.dev/github.com/anthropics/anthropic-sdk-go/v2#BetaEnvironmentWorkService.Ack">Ack</a>(ctx <a href="https://pkg.go.dev/context">context</a>.<a href="https://pkg.go.dev/context#Context">Context</a>, workID <a href="https://pkg.go.dev/builtin#string">string</a>, params <a href="https://pkg.go.dev/github.com/anthropics/anthropic-sdk-go/v2">anthropic</a>.<a href="https://pkg.go.dev/github.com/anthropics/anthropic-sdk-go/v2#BetaEnvironmentWorkAckParams">BetaEnvironmentWorkAckParams</a>) (\*<a href="https://pkg.go.dev/github.com/anthropics/anthropic-sdk-go/v2">anthropic</a>.<a href="https://pkg.go.dev/github.com/anthropics/anthropic-sdk-go/v2#BetaSelfHostedWork">BetaSelfHostedWork</a>, <a href="https://pkg.go.dev/builtin#error">error</a>)</code>
- <code title="post /v1/environments/{environment_id}/work/{work_id}/heartbeat">client.Beta.Environments.Work.<a href="https://pkg.go.dev/github.com/anthropics/anthropic-sdk-go/v2#BetaEnvironmentWorkService.Heartbeat">Heartbeat</a>(ctx <a href="https://pkg.go.dev/context">context</a>.<a href="https://pkg.go.dev/context#Context">Context</a>, workID <a href="https://pkg.go.dev/builtin#string">string</a>, params <a href="https://pkg.go.dev/github.com/anthropics/anthropic-sdk-go/v2">anthropic</a>.<a href="https://pkg.go.dev/github.com/anthropics/anthropic-sdk-go/v2#BetaEnvironmentWorkHeartbeatParams">BetaEnvironmentWorkHeartbeatParams</a>) (\*<a href="https://pkg.go.dev/github.com/anthropics/anthropic-sdk-go/v2">anthropic</a>.<a href="https://pkg.go.dev/github.com/anthropics/anthropic-sdk-go/v2#BetaSelfHostedWorkHeartbeatResponse">BetaSelfHostedWorkHeartbeatResponse</a>, <a href="https://pkg.go.dev/builtin#error">error</a>)</code>
- <code title="get /v1/environments/{environment_id}/work/poll">client.Beta.Environments.Work.<a href="https://pkg.go.dev/github.com/anthropics/anthropic-sdk-go/v2#BetaEnvironmentWorkService.Poll">Poll</a>(ctx <a href="https://pkg.go.dev/context">context</a>.<a href="https://pkg.go.dev/context#Context">Context</a>, environmentID <a href="https://pkg.go.dev/builtin#string">string</a>, params <a href="https://pkg.go.dev/github.com/anthropics/anthropic-sdk-go/v2">anthropic</a>.<a href="https://pkg.go.dev/github.com/anthropics/anthropic-sdk-go/v2#BetaEnvironmentWorkPollParams">BetaEnvironmentWorkPollParams</a>) (\*<a href="https://pkg.go.dev/github.com/anthropics/anthropic-sdk-go/v2">anthropic</a>.<a href="https://pkg.go.dev/github.com/anthropics/anthropic-sdk-go/v2#BetaSelfHostedWork">BetaSelfHostedWork</a>, <a href="https://pkg.go.dev/builtin#error">error</a>)</code>
- <code title="get /v1/environments/{environment_id}/work/stats">client.Beta.Environments.Work.<a href="https://pkg.go.dev/github.com/anthropics/anthropic-sdk-go/v2#BetaEnvironmentWorkService.Stats">Stats</a>(ctx <a href="https://pkg.go.dev/context">context</a>.<a href="https://pkg.go.dev/context#Context">Context</a>, environmentID <a href="https://pkg.go.dev/builtin#string">string</a>, query <a href="https://pkg.go.dev/github.com/anthropics/anthropic-sdk-go/v2">anthropic</a>.<a href="https://pkg.go.dev/github.com/anthropics/anthropic-sdk-go/v2#BetaEnvironmentWorkStatsParams">BetaEnvironmentWorkStatsParams</a>) (\*<a href="https://pkg.go.dev/github.com/anthropics/anthropic-sdk-go/v2">anthropic</a>.<a href="https://pkg.go.dev/github.com/anthropics/anthropic-sdk-go/v2#BetaSelfHostedWorkQueueStats">BetaSelfHostedWorkQueueStats</a>, <a href="https://pkg.go.dev/builtin#error">error</a>)</code>
- <code title="post /v1/environments/{environment_id}/work/{work_id}/stop">client.Beta.Environments.Work.<a href="https://pkg.go.dev/github.com/anthropics/anthropic-sdk-go/v2#BetaEnvironmentWorkService.Stop">Stop</a>(ctx <a href="https://pkg.go.dev/context">context</a>.<a href="https://pkg.go.dev/context#Context">Context</a>, workID <a href="https://pkg.go.dev/builtin#string">string</a>, params <a href="https://pkg.go.dev/github.com/anthropics/anthropic-sdk-go/v2">anthropic</a>.<a href="https://pkg.go.dev/github.com/anthropics/anthropic-sdk-go/v2#BetaEnvironmentWorkStopParams">BetaEnvironmentWorkStopParams</a>) (\*<a href="https://pkg.go.dev/github.com/anthropics/anthropic-sdk-go/v2">anthropic</a>.<a href="https://pkg.go.dev/github.com/anthropics/anthropic-sdk-go/v2#BetaSelfHostedWork">BetaSelfHostedWork</a>, <a href="https://pkg.go.dev/builtin#error">error</a>)</code>

## Sessions

Params Types:

- <a href="https://pkg.go.dev/github.com/anthropics/anthropic-sdk-go/v2">anthropic</a>.<a href="https://pkg.go.dev/github.com/anthropics/anthropic-sdk-go/v2#BetaManagedAgentsAdvisorParams">BetaManagedAgentsAdvisorParams</a>
- <a href="https://pkg.go.dev/github.com/anthropics/anthropic-sdk-go/v2">anthropic</a>.<a href="https://pkg.go.dev/github.com/anthropics/anthropic-sdk-go/v2#BetaManagedAgentsAgentParams">BetaManagedAgentsAgentParams</a>
- <a href="https://pkg.go.dev/github.com/anthropics/anthropic-sdk-go/v2">anthropic</a>.<a href="https://pkg.go.dev/github.com/anthropics/anthropic-sdk-go/v2#BetaManagedAgentsAgentWithOverridesParams">BetaManagedAgentsAgentWithOverridesParams</a>
- <a href="https://pkg.go.dev/github.com/anthropics/anthropic-sdk-go/v2">anthropic</a>.<a href="https://pkg.go.dev/github.com/anthropics/anthropic-sdk-go/v2#BetaManagedAgentsBranchCheckoutParam">BetaManagedAgentsBranchCheckoutParam</a>
- <a href="https://pkg.go.dev/github.com/anthropics/anthropic-sdk-go/v2">anthropic</a>.<a href="https://pkg.go.dev/github.com/anthropics/anthropic-sdk-go/v2#BetaManagedAgentsBudgetLimitParam">BetaManagedAgentsBudgetLimitParam</a>
- <a href="https://pkg.go.dev/github.com/anthropics/anthropic-sdk-go/v2">anthropic</a>.<a href="https://pkg.go.dev/github.com/anthropics/anthropic-sdk-go/v2#BetaManagedAgentsCommitCheckoutParam">BetaManagedAgentsCommitCheckoutParam</a>
- <a href="https://pkg.go.dev/github.com/anthropics/anthropic-sdk-go/v2">anthropic</a>.<a href="https://pkg.go.dev/github.com/anthropics/anthropic-sdk-go/v2#BetaManagedAgentsDeltaType">BetaManagedAgentsDeltaType</a>
- <a href="https://pkg.go.dev/github.com/anthropics/anthropic-sdk-go/v2">anthropic</a>.<a href="https://pkg.go.dev/github.com/anthropics/anthropic-sdk-go/v2#BetaManagedAgentsFileResourceParams">BetaManagedAgentsFileResourceParams</a>
- <a href="https://pkg.go.dev/github.com/anthropics/anthropic-sdk-go/v2">anthropic</a>.<a href="https://pkg.go.dev/github.com/anthropics/anthropic-sdk-go/v2#BetaManagedAgentsGitHubRepositoryResourceParams">BetaManagedAgentsGitHubRepositoryResourceParams</a>
- <a href="https://pkg.go.dev/github.com/anthropics/anthropic-sdk-go/v2">anthropic</a>.<a href="https://pkg.go.dev/github.com/anthropics/anthropic-sdk-go/v2#BetaManagedAgentsMemoryStoreResourceParam">BetaManagedAgentsMemoryStoreResourceParam</a>
- <a href="https://pkg.go.dev/github.com/anthropics/anthropic-sdk-go/v2">anthropic</a>.<a href="https://pkg.go.dev/github.com/anthropics/anthropic-sdk-go/v2#BetaManagedAgentsMultiagentParamsUnion">BetaManagedAgentsMultiagentParamsUnion</a>
- <a href="https://pkg.go.dev/github.com/anthropics/anthropic-sdk-go/v2">anthropic</a>.<a href="https://pkg.go.dev/github.com/anthropics/anthropic-sdk-go/v2#BetaManagedAgentsMultiagentRosterEntryParamsUnion">BetaManagedAgentsMultiagentRosterEntryParamsUnion</a>
- <a href="https://pkg.go.dev/github.com/anthropics/anthropic-sdk-go/v2">anthropic</a>.<a href="https://pkg.go.dev/github.com/anthropics/anthropic-sdk-go/v2#BetaManagedAgentsSessionAgentUpdateParam">BetaManagedAgentsSessionAgentUpdateParam</a>
- <a href="https://pkg.go.dev/github.com/anthropics/anthropic-sdk-go/v2">anthropic</a>.<a href="https://pkg.go.dev/github.com/anthropics/anthropic-sdk-go/v2#BetaManagedAgentsSessionAsyncToolsDisabledParams">BetaManagedAgentsSessionAsyncToolsDisabledParams</a>
- <a href="https://pkg.go.dev/github.com/anthropics/anthropic-sdk-go/v2">anthropic</a>.<a href="https://pkg.go.dev/github.com/anthropics/anthropic-sdk-go/v2#BetaManagedAgentsSessionAsyncToolsEnabledParams">BetaManagedAgentsSessionAsyncToolsEnabledParams</a>
- <a href="https://pkg.go.dev/github.com/anthropics/anthropic-sdk-go/v2">anthropic</a>.<a href="https://pkg.go.dev/github.com/anthropics/anthropic-sdk-go/v2#BetaManagedAgentsSessionAsyncToolsParamsUnion">BetaManagedAgentsSessionAsyncToolsParamsUnion</a>
- <a href="https://pkg.go.dev/github.com/anthropics/anthropic-sdk-go/v2">anthropic</a>.<a href="https://pkg.go.dev/github.com/anthropics/anthropic-sdk-go/v2#BetaManagedAgentsSystemContentBlockParam">BetaManagedAgentsSystemContentBlockParam</a>

Response Types:

- <a href="https://pkg.go.dev/github.com/anthropics/anthropic-sdk-go/v2">anthropic</a>.<a href="https://pkg.go.dev/github.com/anthropics/anthropic-sdk-go/v2#BetaManagedAgentsAgentMessagePreview">BetaManagedAgentsAgentMessagePreview</a>
- <a href="https://pkg.go.dev/github.com/anthropics/anthropic-sdk-go/v2">anthropic</a>.<a href="https://pkg.go.dev/github.com/anthropics/anthropic-sdk-go/v2#BetaManagedAgentsAgentThinkingPreview">BetaManagedAgentsAgentThinkingPreview</a>
- <a href="https://pkg.go.dev/github.com/anthropics/anthropic-sdk-go/v2">anthropic</a>.<a href="https://pkg.go.dev/github.com/anthropics/anthropic-sdk-go/v2#BetaManagedAgentsBranchCheckout">BetaManagedAgentsBranchCheckout</a>
- <a href="https://pkg.go.dev/github.com/anthropics/anthropic-sdk-go/v2">anthropic</a>.<a href="https://pkg.go.dev/github.com/anthropics/anthropic-sdk-go/v2#BetaManagedAgentsBudgetLimit">BetaManagedAgentsBudgetLimit</a>
- <a href="https://pkg.go.dev/github.com/anthropics/anthropic-sdk-go/v2">anthropic</a>.<a href="https://pkg.go.dev/github.com/anthropics/anthropic-sdk-go/v2#BetaManagedAgentsCacheCreationUsage">BetaManagedAgentsCacheCreationUsage</a>
- <a href="https://pkg.go.dev/github.com/anthropics/anthropic-sdk-go/v2">anthropic</a>.<a href="https://pkg.go.dev/github.com/anthropics/anthropic-sdk-go/v2#BetaManagedAgentsCommitCheckout">BetaManagedAgentsCommitCheckout</a>
- <a href="https://pkg.go.dev/github.com/anthropics/anthropic-sdk-go/v2">anthropic</a>.<a href="https://pkg.go.dev/github.com/anthropics/anthropic-sdk-go/v2#BetaManagedAgentsDeletedSession">BetaManagedAgentsDeletedSession</a>
- <a href="https://pkg.go.dev/github.com/anthropics/anthropic-sdk-go/v2">anthropic</a>.<a href="https://pkg.go.dev/github.com/anthropics/anthropic-sdk-go/v2#BetaManagedAgentsDeltaContent">BetaManagedAgentsDeltaContent</a>
- <a href="https://pkg.go.dev/github.com/anthropics/anthropic-sdk-go/v2">anthropic</a>.<a href="https://pkg.go.dev/github.com/anthropics/anthropic-sdk-go/v2#BetaManagedAgentsDeltaEvent">BetaManagedAgentsDeltaEvent</a>
- <a href="https://pkg.go.dev/github.com/anthropics/anthropic-sdk-go/v2">anthropic</a>.<a href="https://pkg.go.dev/github.com/anthropics/anthropic-sdk-go/v2#BetaManagedAgentsMultiagentUnion">BetaManagedAgentsMultiagentUnion</a>
- <a href="https://pkg.go.dev/github.com/anthropics/anthropic-sdk-go/v2">anthropic</a>.<a href="https://pkg.go.dev/github.com/anthropics/anthropic-sdk-go/v2#BetaManagedAgentsOutcomeEvaluationResource">BetaManagedAgentsOutcomeEvaluationResource</a>
- <a href="https://pkg.go.dev/github.com/anthropics/anthropic-sdk-go/v2">anthropic</a>.<a href="https://pkg.go.dev/github.com/anthropics/anthropic-sdk-go/v2#BetaManagedAgentsServerToolUsage">BetaManagedAgentsServerToolUsage</a>
- <a href="https://pkg.go.dev/github.com/anthropics/anthropic-sdk-go/v2">anthropic</a>.<a href="https://pkg.go.dev/github.com/anthropics/anthropic-sdk-go/v2#BetaManagedAgentsSession">BetaManagedAgentsSession</a>
- <a href="https://pkg.go.dev/github.com/anthropics/anthropic-sdk-go/v2">anthropic</a>.<a href="https://pkg.go.dev/github.com/anthropics/anthropic-sdk-go/v2#BetaManagedAgentsSessionAgent">BetaManagedAgentsSessionAgent</a>
- <a href="https://pkg.go.dev/github.com/anthropics/anthropic-sdk-go/v2">anthropic</a>.<a href="https://pkg.go.dev/github.com/anthropics/anthropic-sdk-go/v2#BetaManagedAgentsSessionAsyncToolsUnion">BetaManagedAgentsSessionAsyncToolsUnion</a>
- <a href="https://pkg.go.dev/github.com/anthropics/anthropic-sdk-go/v2">anthropic</a>.<a href="https://pkg.go.dev/github.com/anthropics/anthropic-sdk-go/v2#BetaManagedAgentsSessionAsyncToolsDisabled">BetaManagedAgentsSessionAsyncToolsDisabled</a>
- <a href="https://pkg.go.dev/github.com/anthropics/anthropic-sdk-go/v2">anthropic</a>.<a href="https://pkg.go.dev/github.com/anthropics/anthropic-sdk-go/v2#BetaManagedAgentsSessionAsyncToolsEnabled">BetaManagedAgentsSessionAsyncToolsEnabled</a>
- <a href="https://pkg.go.dev/github.com/anthropics/anthropic-sdk-go/v2">anthropic</a>.<a href="https://pkg.go.dev/github.com/anthropics/anthropic-sdk-go/v2#BetaManagedAgentsSessionMultiagentUnion">BetaManagedAgentsSessionMultiagentUnion</a>
- <a href="https://pkg.go.dev/github.com/anthropics/anthropic-sdk-go/v2">anthropic</a>.<a href="https://pkg.go.dev/github.com/anthropics/anthropic-sdk-go/v2#BetaManagedAgentsSessionMultiagentCoordinator">BetaManagedAgentsSessionMultiagentCoordinator</a>
- <a href="https://pkg.go.dev/github.com/anthropics/anthropic-sdk-go/v2">anthropic</a>.<a href="https://pkg.go.dev/github.com/anthropics/anthropic-sdk-go/v2#BetaManagedAgentsSessionMultiagentSubagentsUnion">BetaManagedAgentsSessionMultiagentSubagentsUnion</a>
- <a href="https://pkg.go.dev/github.com/anthropics/anthropic-sdk-go/v2">anthropic</a>.<a href="https://pkg.go.dev/github.com/anthropics/anthropic-sdk-go/v2#BetaManagedAgentsSessionMultiagentSubagentsEnabled">BetaManagedAgentsSessionMultiagentSubagentsEnabled</a>
- <a href="https://pkg.go.dev/github.com/anthropics/anthropic-sdk-go/v2">anthropic</a>.<a href="https://pkg.go.dev/github.com/anthropics/anthropic-sdk-go/v2#BetaManagedAgentsSessionMultiagentWorkflowsUnion">BetaManagedAgentsSessionMultiagentWorkflowsUnion</a>
- <a href="https://pkg.go.dev/github.com/anthropics/anthropic-sdk-go/v2">anthropic</a>.<a href="https://pkg.go.dev/github.com/anthropics/anthropic-sdk-go/v2#BetaManagedAgentsSessionMultiagentWorkflowsEnabled">BetaManagedAgentsSessionMultiagentWorkflowsEnabled</a>
- <a href="https://pkg.go.dev/github.com/anthropics/anthropic-sdk-go/v2">anthropic</a>.<a href="https://pkg.go.dev/github.com/anthropics/anthropic-sdk-go/v2#BetaManagedAgentsSessionMultiagent20261001">BetaManagedAgentsSessionMultiagent20261001</a>
- <a href="https://pkg.go.dev/github.com/anthropics/anthropic-sdk-go/v2">anthropic</a>.<a href="https://pkg.go.dev/github.com/anthropics/anthropic-sdk-go/v2#BetaManagedAgentsSessionStats">BetaManagedAgentsSessionStats</a>
- <a href="https://pkg.go.dev/github.com/anthropics/anthropic-sdk-go/v2">anthropic</a>.<a href="https://pkg.go.dev/github.com/anthropics/anthropic-sdk-go/v2#BetaManagedAgentsSessionUpdatedEvent">BetaManagedAgentsSessionUpdatedEvent</a>
- <a href="https://pkg.go.dev/github.com/anthropics/anthropic-sdk-go/v2">anthropic</a>.<a href="https://pkg.go.dev/github.com/anthropics/anthropic-sdk-go/v2#BetaManagedAgentsSessionUsage">BetaManagedAgentsSessionUsage</a>
- <a href="https://pkg.go.dev/github.com/anthropics/anthropic-sdk-go/v2">anthropic</a>.<a href="https://pkg.go.dev/github.com/anthropics/anthropic-sdk-go/v2#BetaManagedAgentsSessionUsageEvent">BetaManagedAgentsSessionUsageEvent</a>
- <a href="https://pkg.go.dev/github.com/anthropics/anthropic-sdk-go/v2">anthropic</a>.<a href="https://pkg.go.dev/github.com/anthropics/anthropic-sdk-go/v2#BetaManagedAgentsStartEvent">BetaManagedAgentsStartEvent</a>
- <a href="https://pkg.go.dev/github.com/anthropics/anthropic-sdk-go/v2">anthropic</a>.<a href="https://pkg.go.dev/github.com/anthropics/anthropic-sdk-go/v2#BetaManagedAgentsStartEventPreviewUnion">BetaManagedAgentsStartEventPreviewUnion</a>
- <a href="https://pkg.go.dev/github.com/anthropics/anthropic-sdk-go/v2">anthropic</a>.<a href="https://pkg.go.dev/github.com/anthropics/anthropic-sdk-go/v2#BetaManagedAgentsSystemContentBlock">BetaManagedAgentsSystemContentBlock</a>
- <a href="https://pkg.go.dev/github.com/anthropics/anthropic-sdk-go/v2">anthropic</a>.<a href="https://pkg.go.dev/github.com/anthropics/anthropic-sdk-go/v2#BetaManagedAgentsSystemMessageEvent">BetaManagedAgentsSystemMessageEvent</a>
- <a href="https://pkg.go.dev/github.com/anthropics/anthropic-sdk-go/v2">anthropic</a>.<a href="https://pkg.go.dev/github.com/anthropics/anthropic-sdk-go/v2#BetaManagedAgentsUserToolResultEvent">BetaManagedAgentsUserToolResultEvent</a>

Methods:

- <code title="post /v1/sessions">client.Beta.Sessions.<a href="https://pkg.go.dev/github.com/anthropics/anthropic-sdk-go/v2#BetaSessionService.New">New</a>(ctx <a href="https://pkg.go.dev/context">context</a>.<a href="https://pkg.go.dev/context#Context">Context</a>, params <a href="https://pkg.go.dev/github.com/anthropics/anthropic-sdk-go/v2">anthropic</a>.<a href="https://pkg.go.dev/github.com/anthropics/anthropic-sdk-go/v2#BetaSessionNewParams">BetaSessionNewParams</a>) (\*<a href="https://pkg.go.dev/github.com/anthropics/anthropic-sdk-go/v2">anthropic</a>.<a href="https://pkg.go.dev/github.com/anthropics/anthropic-sdk-go/v2#BetaManagedAgentsSession">BetaManagedAgentsSession</a>, <a href="https://pkg.go.dev/builtin#error">error</a>)</code>
- <code title="get /v1/sessions/{session_id}">client.Beta.Sessions.<a href="https://pkg.go.dev/github.com/anthropics/anthropic-sdk-go/v2#BetaSessionService.Get">Get</a>(ctx <a href="https://pkg.go.dev/context">context</a>.<a href="https://pkg.go.dev/context#Context">Context</a>, sessionID <a href="https://pkg.go.dev/builtin#string">string</a>, query <a href="https://pkg.go.dev/github.com/anthropics/anthropic-sdk-go/v2">anthropic</a>.<a href="https://pkg.go.dev/github.com/anthropics/anthropic-sdk-go/v2#BetaSessionGetParams">BetaSessionGetParams</a>) (\*<a href="https://pkg.go.dev/github.com/anthropics/anthropic-sdk-go/v2">anthropic</a>.<a href="https://pkg.go.dev/github.com/anthropics/anthropic-sdk-go/v2#BetaManagedAgentsSession">BetaManagedAgentsSession</a>, <a href="https://pkg.go.dev/builtin#error">error</a>)</code>
- <code title="post /v1/sessions/{session_id}">client.Beta.Sessions.<a href="https://pkg.go.dev/github.com/anthropics/anthropic-sdk-go/v2#BetaSessionService.Update">Update</a>(ctx <a href="https://pkg.go.dev/context">context</a>.<a href="https://pkg.go.dev/context#Context">Context</a>, sessionID <a href="https://pkg.go.dev/builtin#string">string</a>, params <a href="https://pkg.go.dev/github.com/anthropics/anthropic-sdk-go/v2">anthropic</a>.<a href="https://pkg.go.dev/github.com/anthropics/anthropic-sdk-go/v2#BetaSessionUpdateParams">BetaSessionUpdateParams</a>) (\*<a href="https://pkg.go.dev/github.com/anthropics/anthropic-sdk-go/v2">anthropic</a>.<a href="https://pkg.go.dev/github.com/anthropics/anthropic-sdk-go/v2#BetaManagedAgentsSession">BetaManagedAgentsSession</a>, <a href="https://pkg.go.dev/builtin#error">error</a>)</code>
- <code title="get /v1/sessions">client.Beta.Sessions.<a href="https://pkg.go.dev/github.com/anthropics/anthropic-sdk-go/v2#BetaSessionService.List">List</a>(ctx <a href="https://pkg.go.dev/context">context</a>.<a href="https://pkg.go.dev/context#Context">Context</a>, params <a href="https://pkg.go.dev/github.com/anthropics/anthropic-sdk-go/v2">anthropic</a>.<a href="https://pkg.go.dev/github.com/anthropics/anthropic-sdk-go/v2#BetaSessionListParams">BetaSessionListParams</a>) (\*<a href="https://pkg.go.dev/github.com/anthropics/anthropic-sdk-go/v2/packages/pagination">pagination</a>.<a href="https://pkg.go.dev/github.com/anthropics/anthropic-sdk-go/v2/packages/pagination#BidirectionalPageCursor">BidirectionalPageCursor</a>[<a href="https://pkg.go.dev/github.com/anthropics/anthropic-sdk-go/v2">anthropic</a>.<a href="https://pkg.go.dev/github.com/anthropics/anthropic-sdk-go/v2#BetaManagedAgentsSession">BetaManagedAgentsSession</a>], <a href="https://pkg.go.dev/builtin#error">error</a>)</code>
- <code title="delete /v1/sessions/{session_id}">client.Beta.Sessions.<a href="https://pkg.go.dev/github.com/anthropics/anthropic-sdk-go/v2#BetaSessionService.Delete">Delete</a>(ctx <a href="https://pkg.go.dev/context">context</a>.<a href="https://pkg.go.dev/context#Context">Context</a>, sessionID <a href="https://pkg.go.dev/builtin#string">string</a>, body <a href="https://pkg.go.dev/github.com/anthropics/anthropic-sdk-go/v2">anthropic</a>.<a href="https://pkg.go.dev/github.com/anthropics/anthropic-sdk-go/v2#BetaSessionDeleteParams">BetaSessionDeleteParams</a>) (\*<a href="https://pkg.go.dev/github.com/anthropics/anthropic-sdk-go/v2">anthropic</a>.<a href="https://pkg.go.dev/github.com/anthropics/anthropic-sdk-go/v2#BetaManagedAgentsDeletedSession">BetaManagedAgentsDeletedSession</a>, <a href="https://pkg.go.dev/builtin#error">error</a>)</code>
- <code title="post /v1/sessions/{session_id}/archive">client.Beta.Sessions.<a href="https://pkg.go.dev/github.com/anthropics/anthropic-sdk-go/v2#BetaSessionService.Archive">Archive</a>(ctx <a href="https://pkg.go.dev/context">context</a>.<a href="https://pkg.go.dev/context#Context">Context</a>, sessionID <a href="https://pkg.go.dev/builtin#string">string</a>, body <a href="https://pkg.go.dev/github.com/anthropics/anthropic-sdk-go/v2">anthropic</a>.<a href="https://pkg.go.dev/github.com/anthropics/anthropic-sdk-go/v2#BetaSessionArchiveParams">BetaSessionArchiveParams</a>) (\*<a href="https://pkg.go.dev/github.com/anthropics/anthropic-sdk-go/v2">anthropic</a>.<a href="https://pkg.go.dev/github.com/anthropics/anthropic-sdk-go/v2#BetaManagedAgentsSession">BetaManagedAgentsSession</a>, <a href="https://pkg.go.dev/builtin#error">error</a>)</code>

### Events

Params Types:

- <a href="https://pkg.go.dev/github.com/anthropics/anthropic-sdk-go/v2">anthropic</a>.<a href="https://pkg.go.dev/github.com/anthropics/anthropic-sdk-go/v2#BetaManagedAgentsBase64DocumentSourceParam">BetaManagedAgentsBase64DocumentSourceParam</a>
- <a href="https://pkg.go.dev/github.com/anthropics/anthropic-sdk-go/v2">anthropic</a>.<a href="https://pkg.go.dev/github.com/anthropics/anthropic-sdk-go/v2#BetaManagedAgentsBase64ImageSourceParam">BetaManagedAgentsBase64ImageSourceParam</a>
- <a href="https://pkg.go.dev/github.com/anthropics/anthropic-sdk-go/v2">anthropic</a>.<a href="https://pkg.go.dev/github.com/anthropics/anthropic-sdk-go/v2#BetaManagedAgentsDocumentBlockParam">BetaManagedAgentsDocumentBlockParam</a>
- <a href="https://pkg.go.dev/github.com/anthropics/anthropic-sdk-go/v2">anthropic</a>.<a href="https://pkg.go.dev/github.com/anthropics/anthropic-sdk-go/v2#BetaManagedAgentsEventParamsUnion">BetaManagedAgentsEventParamsUnion</a>
- <a href="https://pkg.go.dev/github.com/anthropics/anthropic-sdk-go/v2">anthropic</a>.<a href="https://pkg.go.dev/github.com/anthropics/anthropic-sdk-go/v2#BetaManagedAgentsFileDocumentSourceParam">BetaManagedAgentsFileDocumentSourceParam</a>
- <a href="https://pkg.go.dev/github.com/anthropics/anthropic-sdk-go/v2">anthropic</a>.<a href="https://pkg.go.dev/github.com/anthropics/anthropic-sdk-go/v2#BetaManagedAgentsFileImageSourceParam">BetaManagedAgentsFileImageSourceParam</a>
- <a href="https://pkg.go.dev/github.com/anthropics/anthropic-sdk-go/v2">anthropic</a>.<a href="https://pkg.go.dev/github.com/anthropics/anthropic-sdk-go/v2#BetaManagedAgentsFileRubricParams">BetaManagedAgentsFileRubricParams</a>
- <a href="https://pkg.go.dev/github.com/anthropics/anthropic-sdk-go/v2">anthropic</a>.<a href="https://pkg.go.dev/github.com/anthropics/anthropic-sdk-go/v2#BetaManagedAgentsImageBlockParam">BetaManagedAgentsImageBlockParam</a>
- <a href="https://pkg.go.dev/github.com/anthropics/anthropic-sdk-go/v2">anthropic</a>.<a href="https://pkg.go.dev/github.com/anthropics/anthropic-sdk-go/v2#BetaManagedAgentsPlainTextDocumentSourceParam">BetaManagedAgentsPlainTextDocumentSourceParam</a>
- <a href="https://pkg.go.dev/github.com/anthropics/anthropic-sdk-go/v2">anthropic</a>.<a href="https://pkg.go.dev/github.com/anthropics/anthropic-sdk-go/v2#BetaManagedAgentsRedactedBlockParam">BetaManagedAgentsRedactedBlockParam</a>
- <a href="https://pkg.go.dev/github.com/anthropics/anthropic-sdk-go/v2">anthropic</a>.<a href="https://pkg.go.dev/github.com/anthropics/anthropic-sdk-go/v2#BetaManagedAgentsSearchResultBlockParam">BetaManagedAgentsSearchResultBlockParam</a>
- <a href="https://pkg.go.dev/github.com/anthropics/anthropic-sdk-go/v2">anthropic</a>.<a href="https://pkg.go.dev/github.com/anthropics/anthropic-sdk-go/v2#BetaManagedAgentsSearchResultCitationsParam">BetaManagedAgentsSearchResultCitationsParam</a>
- <a href="https://pkg.go.dev/github.com/anthropics/anthropic-sdk-go/v2">anthropic</a>.<a href="https://pkg.go.dev/github.com/anthropics/anthropic-sdk-go/v2#BetaManagedAgentsSearchResultContentParam">BetaManagedAgentsSearchResultContentParam</a>
- <a href="https://pkg.go.dev/github.com/anthropics/anthropic-sdk-go/v2">anthropic</a>.<a href="https://pkg.go.dev/github.com/anthropics/anthropic-sdk-go/v2#BetaManagedAgentsSessionEventType">BetaManagedAgentsSessionEventType</a>
- <a href="https://pkg.go.dev/github.com/anthropics/anthropic-sdk-go/v2">anthropic</a>.<a href="https://pkg.go.dev/github.com/anthropics/anthropic-sdk-go/v2#BetaManagedAgentsSystemMessageEventParams">BetaManagedAgentsSystemMessageEventParams</a>
- <a href="https://pkg.go.dev/github.com/anthropics/anthropic-sdk-go/v2">anthropic</a>.<a href="https://pkg.go.dev/github.com/anthropics/anthropic-sdk-go/v2#BetaManagedAgentsTextBlockParam">BetaManagedAgentsTextBlockParam</a>
- <a href="https://pkg.go.dev/github.com/anthropics/anthropic-sdk-go/v2">anthropic</a>.<a href="https://pkg.go.dev/github.com/anthropics/anthropic-sdk-go/v2#BetaManagedAgentsTextRubricParams">BetaManagedAgentsTextRubricParams</a>
- <a href="https://pkg.go.dev/github.com/anthropics/anthropic-sdk-go/v2">anthropic</a>.<a href="https://pkg.go.dev/github.com/anthropics/anthropic-sdk-go/v2#BetaManagedAgentsURLDocumentSourceParam">BetaManagedAgentsURLDocumentSourceParam</a>
- <a href="https://pkg.go.dev/github.com/anthropics/anthropic-sdk-go/v2">anthropic</a>.<a href="https://pkg.go.dev/github.com/anthropics/anthropic-sdk-go/v2#BetaManagedAgentsURLImageSourceParam">BetaManagedAgentsURLImageSourceParam</a>
- <a href="https://pkg.go.dev/github.com/anthropics/anthropic-sdk-go/v2">anthropic</a>.<a href="https://pkg.go.dev/github.com/anthropics/anthropic-sdk-go/v2#BetaManagedAgentsUserCustomToolResultEventParams">BetaManagedAgentsUserCustomToolResultEventParams</a>
- <a href="https://pkg.go.dev/github.com/anthropics/anthropic-sdk-go/v2">anthropic</a>.<a href="https://pkg.go.dev/github.com/anthropics/anthropic-sdk-go/v2#BetaManagedAgentsUserDefineOutcomeEventParams">BetaManagedAgentsUserDefineOutcomeEventParams</a>
- <a href="https://pkg.go.dev/github.com/anthropics/anthropic-sdk-go/v2">anthropic</a>.<a href="https://pkg.go.dev/github.com/anthropics/anthropic-sdk-go/v2#BetaManagedAgentsUserInterruptEventParams">BetaManagedAgentsUserInterruptEventParams</a>
- <a href="https://pkg.go.dev/github.com/anthropics/anthropic-sdk-go/v2">anthropic</a>.<a href="https://pkg.go.dev/github.com/anthropics/anthropic-sdk-go/v2#BetaManagedAgentsUserMessageEventParams">BetaManagedAgentsUserMessageEventParams</a>
- <a href="https://pkg.go.dev/github.com/anthropics/anthropic-sdk-go/v2">anthropic</a>.<a href="https://pkg.go.dev/github.com/anthropics/anthropic-sdk-go/v2#BetaManagedAgentsUserToolConfirmationEventParams">BetaManagedAgentsUserToolConfirmationEventParams</a>
- <a href="https://pkg.go.dev/github.com/anthropics/anthropic-sdk-go/v2">anthropic</a>.<a href="https://pkg.go.dev/github.com/anthropics/anthropic-sdk-go/v2#BetaManagedAgentsUserToolResultEventParams">BetaManagedAgentsUserToolResultEventParams</a>

Response Types:

- <a href="https://pkg.go.dev/github.com/anthropics/anthropic-sdk-go/v2">anthropic</a>.<a href="https://pkg.go.dev/github.com/anthropics/anthropic-sdk-go/v2#BetaManagedAgentsAgentAutoEvaluatedPermissionUnion">BetaManagedAgentsAgentAutoEvaluatedPermissionUnion</a>
- <a href="https://pkg.go.dev/github.com/anthropics/anthropic-sdk-go/v2">anthropic</a>.<a href="https://pkg.go.dev/github.com/anthropics/anthropic-sdk-go/v2#BetaManagedAgentsAgentAutoEvaluatedPermissionAllow">BetaManagedAgentsAgentAutoEvaluatedPermissionAllow</a>
- <a href="https://pkg.go.dev/github.com/anthropics/anthropic-sdk-go/v2">anthropic</a>.<a href="https://pkg.go.dev/github.com/anthropics/anthropic-sdk-go/v2#BetaManagedAgentsAgentAutoEvaluatedPermissionAsk">BetaManagedAgentsAgentAutoEvaluatedPermissionAsk</a>
- <a href="https://pkg.go.dev/github.com/anthropics/anthropic-sdk-go/v2">anthropic</a>.<a href="https://pkg.go.dev/github.com/anthropics/anthropic-sdk-go/v2#BetaManagedAgentsAgentAutoEvaluatedPermissionDeny">BetaManagedAgentsAgentAutoEvaluatedPermissionDeny</a>
- <a href="https://pkg.go.dev/github.com/anthropics/anthropic-sdk-go/v2">anthropic</a>.<a href="https://pkg.go.dev/github.com/anthropics/anthropic-sdk-go/v2#BetaManagedAgentsAgentCustomToolUseEvent">BetaManagedAgentsAgentCustomToolUseEvent</a>
- <a href="https://pkg.go.dev/github.com/anthropics/anthropic-sdk-go/v2">anthropic</a>.<a href="https://pkg.go.dev/github.com/anthropics/anthropic-sdk-go/v2#BetaManagedAgentsAgentEvaluatedPermission">BetaManagedAgentsAgentEvaluatedPermission</a>
- <a href="https://pkg.go.dev/github.com/anthropics/anthropic-sdk-go/v2">anthropic</a>.<a href="https://pkg.go.dev/github.com/anthropics/anthropic-sdk-go/v2#BetaManagedAgentsAgentMCPToolResultEvent">BetaManagedAgentsAgentMCPToolResultEvent</a>
- <a href="https://pkg.go.dev/github.com/anthropics/anthropic-sdk-go/v2">anthropic</a>.<a href="https://pkg.go.dev/github.com/anthropics/anthropic-sdk-go/v2#BetaManagedAgentsAgentMCPToolUseEvent">BetaManagedAgentsAgentMCPToolUseEvent</a>
- <a href="https://pkg.go.dev/github.com/anthropics/anthropic-sdk-go/v2">anthropic</a>.<a href="https://pkg.go.dev/github.com/anthropics/anthropic-sdk-go/v2#BetaManagedAgentsAgentMessageEvent">BetaManagedAgentsAgentMessageEvent</a>
- <a href="https://pkg.go.dev/github.com/anthropics/anthropic-sdk-go/v2">anthropic</a>.<a href="https://pkg.go.dev/github.com/anthropics/anthropic-sdk-go/v2#BetaManagedAgentsAgentThinkingEvent">BetaManagedAgentsAgentThinkingEvent</a>
- <a href="https://pkg.go.dev/github.com/anthropics/anthropic-sdk-go/v2">anthropic</a>.<a href="https://pkg.go.dev/github.com/anthropics/anthropic-sdk-go/v2#BetaManagedAgentsAgentThreadContextCompactedEvent">BetaManagedAgentsAgentThreadContextCompactedEvent</a>
- <a href="https://pkg.go.dev/github.com/anthropics/anthropic-sdk-go/v2">anthropic</a>.<a href="https://pkg.go.dev/github.com/anthropics/anthropic-sdk-go/v2#BetaManagedAgentsAgentThreadMessageReceivedEvent">BetaManagedAgentsAgentThreadMessageReceivedEvent</a>
- <a href="https://pkg.go.dev/github.com/anthropics/anthropic-sdk-go/v2">anthropic</a>.<a href="https://pkg.go.dev/github.com/anthropics/anthropic-sdk-go/v2#BetaManagedAgentsAgentThreadMessageSentEvent">BetaManagedAgentsAgentThreadMessageSentEvent</a>
- <a href="https://pkg.go.dev/github.com/anthropics/anthropic-sdk-go/v2">anthropic</a>.<a href="https://pkg.go.dev/github.com/anthropics/anthropic-sdk-go/v2#BetaManagedAgentsAgentToolEvaluationUnion">BetaManagedAgentsAgentToolEvaluationUnion</a>
- <a href="https://pkg.go.dev/github.com/anthropics/anthropic-sdk-go/v2">anthropic</a>.<a href="https://pkg.go.dev/github.com/anthropics/anthropic-sdk-go/v2#BetaManagedAgentsAgentToolEvaluationAlwaysAllow">BetaManagedAgentsAgentToolEvaluationAlwaysAllow</a>
- <a href="https://pkg.go.dev/github.com/anthropics/anthropic-sdk-go/v2">anthropic</a>.<a href="https://pkg.go.dev/github.com/anthropics/anthropic-sdk-go/v2#BetaManagedAgentsAgentToolEvaluationAlwaysAsk">BetaManagedAgentsAgentToolEvaluationAlwaysAsk</a>
- <a href="https://pkg.go.dev/github.com/anthropics/anthropic-sdk-go/v2">anthropic</a>.<a href="https://pkg.go.dev/github.com/anthropics/anthropic-sdk-go/v2#BetaManagedAgentsAgentToolEvaluationAuto">BetaManagedAgentsAgentToolEvaluationAuto</a>
- <a href="https://pkg.go.dev/github.com/anthropics/anthropic-sdk-go/v2">anthropic</a>.<a href="https://pkg.go.dev/github.com/anthropics/anthropic-sdk-go/v2#BetaManagedAgentsAgentToolResultEvent">BetaManagedAgentsAgentToolResultEvent</a>
- <a href="https://pkg.go.dev/github.com/anthropics/anthropic-sdk-go/v2">anthropic</a>.<a href="https://pkg.go.dev/github.com/anthropics/anthropic-sdk-go/v2#BetaManagedAgentsAgentToolUseEvent">BetaManagedAgentsAgentToolUseEvent</a>
- <a href="https://pkg.go.dev/github.com/anthropics/anthropic-sdk-go/v2">anthropic</a>.<a href="https://pkg.go.dev/github.com/anthropics/anthropic-sdk-go/v2#BetaManagedAgentsBase64DocumentSource">BetaManagedAgentsBase64DocumentSource</a>
- <a href="https://pkg.go.dev/github.com/anthropics/anthropic-sdk-go/v2">anthropic</a>.<a href="https://pkg.go.dev/github.com/anthropics/anthropic-sdk-go/v2#BetaManagedAgentsBase64ImageSource">BetaManagedAgentsBase64ImageSource</a>
- <a href="https://pkg.go.dev/github.com/anthropics/anthropic-sdk-go/v2">anthropic</a>.<a href="https://pkg.go.dev/github.com/anthropics/anthropic-sdk-go/v2#BetaManagedAgentsBillingErrorObject">BetaManagedAgentsBillingErrorObject</a>
- <a href="https://pkg.go.dev/github.com/anthropics/anthropic-sdk-go/v2">anthropic</a>.<a href="https://pkg.go.dev/github.com/anthropics/anthropic-sdk-go/v2#BetaManagedAgentsCompactionLimitReachedErrorObject">BetaManagedAgentsCompactionLimitReachedErrorObject</a>
- <a href="https://pkg.go.dev/github.com/anthropics/anthropic-sdk-go/v2">anthropic</a>.<a href="https://pkg.go.dev/github.com/anthropics/anthropic-sdk-go/v2#BetaManagedAgentsCredentialHostUnreachableErrorObject">BetaManagedAgentsCredentialHostUnreachableErrorObject</a>
- <a href="https://pkg.go.dev/github.com/anthropics/anthropic-sdk-go/v2">anthropic</a>.<a href="https://pkg.go.dev/github.com/anthropics/anthropic-sdk-go/v2#BetaManagedAgentsDocumentBlock">BetaManagedAgentsDocumentBlock</a>
- <a href="https://pkg.go.dev/github.com/anthropics/anthropic-sdk-go/v2">anthropic</a>.<a href="https://pkg.go.dev/github.com/anthropics/anthropic-sdk-go/v2#BetaManagedAgentsFileDocumentSource">BetaManagedAgentsFileDocumentSource</a>
- <a href="https://pkg.go.dev/github.com/anthropics/anthropic-sdk-go/v2">anthropic</a>.<a href="https://pkg.go.dev/github.com/anthropics/anthropic-sdk-go/v2#BetaManagedAgentsFileImageSource">BetaManagedAgentsFileImageSource</a>
- <a href="https://pkg.go.dev/github.com/anthropics/anthropic-sdk-go/v2">anthropic</a>.<a href="https://pkg.go.dev/github.com/anthropics/anthropic-sdk-go/v2#BetaManagedAgentsFileNotFoundErrorObject">BetaManagedAgentsFileNotFoundErrorObject</a>
- <a href="https://pkg.go.dev/github.com/anthropics/anthropic-sdk-go/v2">anthropic</a>.<a href="https://pkg.go.dev/github.com/anthropics/anthropic-sdk-go/v2#BetaManagedAgentsFileRubric">BetaManagedAgentsFileRubric</a>
- <a href="https://pkg.go.dev/github.com/anthropics/anthropic-sdk-go/v2">anthropic</a>.<a href="https://pkg.go.dev/github.com/anthropics/anthropic-sdk-go/v2#BetaManagedAgentsImageBlock">BetaManagedAgentsImageBlock</a>
- <a href="https://pkg.go.dev/github.com/anthropics/anthropic-sdk-go/v2">anthropic</a>.<a href="https://pkg.go.dev/github.com/anthropics/anthropic-sdk-go/v2#BetaManagedAgentsImageDimensionsTooLargeErrorObject">BetaManagedAgentsImageDimensionsTooLargeErrorObject</a>
- <a href="https://pkg.go.dev/github.com/anthropics/anthropic-sdk-go/v2">anthropic</a>.<a href="https://pkg.go.dev/github.com/anthropics/anthropic-sdk-go/v2#BetaManagedAgentsMaxWorkflowRunsWorkflowRunErrorObject">BetaManagedAgentsMaxWorkflowRunsWorkflowRunErrorObject</a>
- <a href="https://pkg.go.dev/github.com/anthropics/anthropic-sdk-go/v2">anthropic</a>.<a href="https://pkg.go.dev/github.com/anthropics/anthropic-sdk-go/v2#BetaManagedAgentsMCPAuthenticationFailedErrorObject">BetaManagedAgentsMCPAuthenticationFailedErrorObject</a>
- <a href="https://pkg.go.dev/github.com/anthropics/anthropic-sdk-go/v2">anthropic</a>.<a href="https://pkg.go.dev/github.com/anthropics/anthropic-sdk-go/v2#BetaManagedAgentsMCPConnectionFailedErrorObject">BetaManagedAgentsMCPConnectionFailedErrorObject</a>
- <a href="https://pkg.go.dev/github.com/anthropics/anthropic-sdk-go/v2">anthropic</a>.<a href="https://pkg.go.dev/github.com/anthropics/anthropic-sdk-go/v2#BetaManagedAgentsMediaDownloadFailedErrorObject">BetaManagedAgentsMediaDownloadFailedErrorObject</a>
- <a href="https://pkg.go.dev/github.com/anthropics/anthropic-sdk-go/v2">anthropic</a>.<a href="https://pkg.go.dev/github.com/anthropics/anthropic-sdk-go/v2#BetaManagedAgentsMediaProcessingFailedErrorObject">BetaManagedAgentsMediaProcessingFailedErrorObject</a>
- <a href="https://pkg.go.dev/github.com/anthropics/anthropic-sdk-go/v2">anthropic</a>.<a href="https://pkg.go.dev/github.com/anthropics/anthropic-sdk-go/v2#BetaManagedAgentsMediaRejectedErrorObject">BetaManagedAgentsMediaRejectedErrorObject</a>
- <a href="https://pkg.go.dev/github.com/anthropics/anthropic-sdk-go/v2">anthropic</a>.<a href="https://pkg.go.dev/github.com/anthropics/anthropic-sdk-go/v2#BetaManagedAgentsModelOverloadedErrorObject">BetaManagedAgentsModelOverloadedErrorObject</a>
- <a href="https://pkg.go.dev/github.com/anthropics/anthropic-sdk-go/v2">anthropic</a>.<a href="https://pkg.go.dev/github.com/anthropics/anthropic-sdk-go/v2#BetaManagedAgentsModelRateLimitedErrorObject">BetaManagedAgentsModelRateLimitedErrorObject</a>
- <a href="https://pkg.go.dev/github.com/anthropics/anthropic-sdk-go/v2">anthropic</a>.<a href="https://pkg.go.dev/github.com/anthropics/anthropic-sdk-go/v2#BetaManagedAgentsModelRequestFailedErrorObject">BetaManagedAgentsModelRequestFailedErrorObject</a>
- <a href="https://pkg.go.dev/github.com/anthropics/anthropic-sdk-go/v2">anthropic</a>.<a href="https://pkg.go.dev/github.com/anthropics/anthropic-sdk-go/v2#BetaManagedAgentsPlainTextDocumentSource">BetaManagedAgentsPlainTextDocumentSource</a>
- <a href="https://pkg.go.dev/github.com/anthropics/anthropic-sdk-go/v2">anthropic</a>.<a href="https://pkg.go.dev/github.com/anthropics/anthropic-sdk-go/v2#BetaManagedAgentsProgramWorkflowRunErrorObject">BetaManagedAgentsProgramWorkflowRunErrorObject</a>
- <a href="https://pkg.go.dev/github.com/anthropics/anthropic-sdk-go/v2">anthropic</a>.<a href="https://pkg.go.dev/github.com/anthropics/anthropic-sdk-go/v2#BetaManagedAgentsRedactedBlock">BetaManagedAgentsRedactedBlock</a>
- <a href="https://pkg.go.dev/github.com/anthropics/anthropic-sdk-go/v2">anthropic</a>.<a href="https://pkg.go.dev/github.com/anthropics/anthropic-sdk-go/v2#BetaManagedAgentsRepositoryAuthenticationErrorObject">BetaManagedAgentsRepositoryAuthenticationErrorObject</a>
- <a href="https://pkg.go.dev/github.com/anthropics/anthropic-sdk-go/v2">anthropic</a>.<a href="https://pkg.go.dev/github.com/anthropics/anthropic-sdk-go/v2#BetaManagedAgentsRepositoryCheckoutErrorObject">BetaManagedAgentsRepositoryCheckoutErrorObject</a>
- <a href="https://pkg.go.dev/github.com/anthropics/anthropic-sdk-go/v2">anthropic</a>.<a href="https://pkg.go.dev/github.com/anthropics/anthropic-sdk-go/v2#BetaManagedAgentsRepositoryCloneErrorObject">BetaManagedAgentsRepositoryCloneErrorObject</a>
- <a href="https://pkg.go.dev/github.com/anthropics/anthropic-sdk-go/v2">anthropic</a>.<a href="https://pkg.go.dev/github.com/anthropics/anthropic-sdk-go/v2#BetaManagedAgentsRepositoryForbiddenErrorObject">BetaManagedAgentsRepositoryForbiddenErrorObject</a>
- <a href="https://pkg.go.dev/github.com/anthropics/anthropic-sdk-go/v2">anthropic</a>.<a href="https://pkg.go.dev/github.com/anthropics/anthropic-sdk-go/v2#BetaManagedAgentsRepositoryNotFoundErrorObject">BetaManagedAgentsRepositoryNotFoundErrorObject</a>
- <a href="https://pkg.go.dev/github.com/anthropics/anthropic-sdk-go/v2">anthropic</a>.<a href="https://pkg.go.dev/github.com/anthropics/anthropic-sdk-go/v2#BetaManagedAgentsRetryStatusExhausted">BetaManagedAgentsRetryStatusExhausted</a>
- <a href="https://pkg.go.dev/github.com/anthropics/anthropic-sdk-go/v2">anthropic</a>.<a href="https://pkg.go.dev/github.com/anthropics/anthropic-sdk-go/v2#BetaManagedAgentsRetryStatusRetrying">BetaManagedAgentsRetryStatusRetrying</a>
- <a href="https://pkg.go.dev/github.com/anthropics/anthropic-sdk-go/v2">anthropic</a>.<a href="https://pkg.go.dev/github.com/anthropics/anthropic-sdk-go/v2#BetaManagedAgentsRetryStatusTerminal">BetaManagedAgentsRetryStatusTerminal</a>
- <a href="https://pkg.go.dev/github.com/anthropics/anthropic-sdk-go/v2">anthropic</a>.<a href="https://pkg.go.dev/github.com/anthropics/anthropic-sdk-go/v2#BetaManagedAgentsSearchResultBlock">BetaManagedAgentsSearchResultBlock</a>
- <a href="https://pkg.go.dev/github.com/anthropics/anthropic-sdk-go/v2">anthropic</a>.<a href="https://pkg.go.dev/github.com/anthropics/anthropic-sdk-go/v2#BetaManagedAgentsSearchResultCitations">BetaManagedAgentsSearchResultCitations</a>
- <a href="https://pkg.go.dev/github.com/anthropics/anthropic-sdk-go/v2">anthropic</a>.<a href="https://pkg.go.dev/github.com/anthropics/anthropic-sdk-go/v2#BetaManagedAgentsSearchResultContent">BetaManagedAgentsSearchResultContent</a>
- <a href="https://pkg.go.dev/github.com/anthropics/anthropic-sdk-go/v2">anthropic</a>.<a href="https://pkg.go.dev/github.com/anthropics/anthropic-sdk-go/v2#BetaManagedAgentsSendSessionEvents">BetaManagedAgentsSendSessionEvents</a>
- <a href="https://pkg.go.dev/github.com/anthropics/anthropic-sdk-go/v2">anthropic</a>.<a href="https://pkg.go.dev/github.com/anthropics/anthropic-sdk-go/v2#BetaManagedAgentsSessionBudgetReached">BetaManagedAgentsSessionBudgetReached</a>
- <a href="https://pkg.go.dev/github.com/anthropics/anthropic-sdk-go/v2">anthropic</a>.<a href="https://pkg.go.dev/github.com/anthropics/anthropic-sdk-go/v2#BetaManagedAgentsSessionDeletedEvent">BetaManagedAgentsSessionDeletedEvent</a>
- <a href="https://pkg.go.dev/github.com/anthropics/anthropic-sdk-go/v2">anthropic</a>.<a href="https://pkg.go.dev/github.com/anthropics/anthropic-sdk-go/v2#BetaManagedAgentsSessionEndTurn">BetaManagedAgentsSessionEndTurn</a>
- <a href="https://pkg.go.dev/github.com/anthropics/anthropic-sdk-go/v2">anthropic</a>.<a href="https://pkg.go.dev/github.com/anthropics/anthropic-sdk-go/v2#BetaManagedAgentsSessionErrorEvent">BetaManagedAgentsSessionErrorEvent</a>
- <a href="https://pkg.go.dev/github.com/anthropics/anthropic-sdk-go/v2">anthropic</a>.<a href="https://pkg.go.dev/github.com/anthropics/anthropic-sdk-go/v2#BetaManagedAgentsSessionEventUnion">BetaManagedAgentsSessionEventUnion</a>
- <a href="https://pkg.go.dev/github.com/anthropics/anthropic-sdk-go/v2">anthropic</a>.<a href="https://pkg.go.dev/github.com/anthropics/anthropic-sdk-go/v2#BetaManagedAgentsSessionRefusal">BetaManagedAgentsSessionRefusal</a>
- <a href="https://pkg.go.dev/github.com/anthropics/anthropic-sdk-go/v2">anthropic</a>.<a href="https://pkg.go.dev/github.com/anthropics/anthropic-sdk-go/v2#BetaManagedAgentsSessionRefusalStopDetails">BetaManagedAgentsSessionRefusalStopDetails</a>
- <a href="https://pkg.go.dev/github.com/anthropics/anthropic-sdk-go/v2">anthropic</a>.<a href="https://pkg.go.dev/github.com/anthropics/anthropic-sdk-go/v2#BetaManagedAgentsSessionRequiresAction">BetaManagedAgentsSessionRequiresAction</a>
- <a href="https://pkg.go.dev/github.com/anthropics/anthropic-sdk-go/v2">anthropic</a>.<a href="https://pkg.go.dev/github.com/anthropics/anthropic-sdk-go/v2#BetaManagedAgentsSessionRetriesExhausted">BetaManagedAgentsSessionRetriesExhausted</a>
- <a href="https://pkg.go.dev/github.com/anthropics/anthropic-sdk-go/v2">anthropic</a>.<a href="https://pkg.go.dev/github.com/anthropics/anthropic-sdk-go/v2#BetaManagedAgentsSessionStatusIdleEvent">BetaManagedAgentsSessionStatusIdleEvent</a>
- <a href="https://pkg.go.dev/github.com/anthropics/anthropic-sdk-go/v2">anthropic</a>.<a href="https://pkg.go.dev/github.com/anthropics/anthropic-sdk-go/v2#BetaManagedAgentsSessionStatusRescheduledEvent">BetaManagedAgentsSessionStatusRescheduledEvent</a>
- <a href="https://pkg.go.dev/github.com/anthropics/anthropic-sdk-go/v2">anthropic</a>.<a href="https://pkg.go.dev/github.com/anthropics/anthropic-sdk-go/v2#BetaManagedAgentsSessionStatusRunningEvent">BetaManagedAgentsSessionStatusRunningEvent</a>
- <a href="https://pkg.go.dev/github.com/anthropics/anthropic-sdk-go/v2">anthropic</a>.<a href="https://pkg.go.dev/github.com/anthropics/anthropic-sdk-go/v2#BetaManagedAgentsSessionStatusTerminatedEvent">BetaManagedAgentsSessionStatusTerminatedEvent</a>
- <a href="https://pkg.go.dev/github.com/anthropics/anthropic-sdk-go/v2">anthropic</a>.<a href="https://pkg.go.dev/github.com/anthropics/anthropic-sdk-go/v2#BetaManagedAgentsSessionThreadCreatedEvent">BetaManagedAgentsSessionThreadCreatedEvent</a>
- <a href="https://pkg.go.dev/github.com/anthropics/anthropic-sdk-go/v2">anthropic</a>.<a href="https://pkg.go.dev/github.com/anthropics/anthropic-sdk-go/v2#BetaManagedAgentsSessionThreadStatusIdleEvent">BetaManagedAgentsSessionThreadStatusIdleEvent</a>
- <a href="https://pkg.go.dev/github.com/anthropics/anthropic-sdk-go/v2">anthropic</a>.<a href="https://pkg.go.dev/github.com/anthropics/anthropic-sdk-go/v2#BetaManagedAgentsSessionThreadStatusRescheduledEvent">BetaManagedAgentsSessionThreadStatusRescheduledEvent</a>
- <a href="https://pkg.go.dev/github.com/anthropics/anthropic-sdk-go/v2">anthropic</a>.<a href="https://pkg.go.dev/github.com/anthropics/anthropic-sdk-go/v2#BetaManagedAgentsSessionThreadStatusRunningEvent">BetaManagedAgentsSessionThreadStatusRunningEvent</a>
- <a href="https://pkg.go.dev/github.com/anthropics/anthropic-sdk-go/v2">anthropic</a>.<a href="https://pkg.go.dev/github.com/anthropics/anthropic-sdk-go/v2#BetaManagedAgentsSessionThreadStatusTerminatedEvent">BetaManagedAgentsSessionThreadStatusTerminatedEvent</a>
- <a href="https://pkg.go.dev/github.com/anthropics/anthropic-sdk-go/v2">anthropic</a>.<a href="https://pkg.go.dev/github.com/anthropics/anthropic-sdk-go/v2#BetaManagedAgentsSessionUsageSnapshot">BetaManagedAgentsSessionUsageSnapshot</a>
- <a href="https://pkg.go.dev/github.com/anthropics/anthropic-sdk-go/v2">anthropic</a>.<a href="https://pkg.go.dev/github.com/anthropics/anthropic-sdk-go/v2#BetaManagedAgentsSpanModelRequestEndEvent">BetaManagedAgentsSpanModelRequestEndEvent</a>
- <a href="https://pkg.go.dev/github.com/anthropics/anthropic-sdk-go/v2">anthropic</a>.<a href="https://pkg.go.dev/github.com/anthropics/anthropic-sdk-go/v2#BetaManagedAgentsSpanModelRequestStartEvent">BetaManagedAgentsSpanModelRequestStartEvent</a>
- <a href="https://pkg.go.dev/github.com/anthropics/anthropic-sdk-go/v2">anthropic</a>.<a href="https://pkg.go.dev/github.com/anthropics/anthropic-sdk-go/v2#BetaManagedAgentsSpanModelUsage">BetaManagedAgentsSpanModelUsage</a>
- <a href="https://pkg.go.dev/github.com/anthropics/anthropic-sdk-go/v2">anthropic</a>.<a href="https://pkg.go.dev/github.com/anthropics/anthropic-sdk-go/v2#BetaManagedAgentsSpanOutcomeEvaluationEndEvent">BetaManagedAgentsSpanOutcomeEvaluationEndEvent</a>
- <a href="https://pkg.go.dev/github.com/anthropics/anthropic-sdk-go/v2">anthropic</a>.<a href="https://pkg.go.dev/github.com/anthropics/anthropic-sdk-go/v2#BetaManagedAgentsSpanOutcomeEvaluationOngoingEvent">BetaManagedAgentsSpanOutcomeEvaluationOngoingEvent</a>
- <a href="https://pkg.go.dev/github.com/anthropics/anthropic-sdk-go/v2">anthropic</a>.<a href="https://pkg.go.dev/github.com/anthropics/anthropic-sdk-go/v2#BetaManagedAgentsSpanOutcomeEvaluationStartEvent">BetaManagedAgentsSpanOutcomeEvaluationStartEvent</a>
- <a href="https://pkg.go.dev/github.com/anthropics/anthropic-sdk-go/v2">anthropic</a>.<a href="https://pkg.go.dev/github.com/anthropics/anthropic-sdk-go/v2#BetaManagedAgentsStreamSessionEventsUnion">BetaManagedAgentsStreamSessionEventsUnion</a>
- <a href="https://pkg.go.dev/github.com/anthropics/anthropic-sdk-go/v2">anthropic</a>.<a href="https://pkg.go.dev/github.com/anthropics/anthropic-sdk-go/v2#BetaManagedAgentsTextBlock">BetaManagedAgentsTextBlock</a>
- <a href="https://pkg.go.dev/github.com/anthropics/anthropic-sdk-go/v2">anthropic</a>.<a href="https://pkg.go.dev/github.com/anthropics/anthropic-sdk-go/v2#BetaManagedAgentsTextRubric">BetaManagedAgentsTextRubric</a>
- <a href="https://pkg.go.dev/github.com/anthropics/anthropic-sdk-go/v2">anthropic</a>.<a href="https://pkg.go.dev/github.com/anthropics/anthropic-sdk-go/v2#BetaManagedAgentsThreadLimitWorkflowRunErrorObject">BetaManagedAgentsThreadLimitWorkflowRunErrorObject</a>
- <a href="https://pkg.go.dev/github.com/anthropics/anthropic-sdk-go/v2">anthropic</a>.<a href="https://pkg.go.dev/github.com/anthropics/anthropic-sdk-go/v2#BetaManagedAgentsTimeoutWorkflowRunErrorObject">BetaManagedAgentsTimeoutWorkflowRunErrorObject</a>
- <a href="https://pkg.go.dev/github.com/anthropics/anthropic-sdk-go/v2">anthropic</a>.<a href="https://pkg.go.dev/github.com/anthropics/anthropic-sdk-go/v2#BetaManagedAgentsToolUseLimitReachedErrorObject">BetaManagedAgentsToolUseLimitReachedErrorObject</a>
- <a href="https://pkg.go.dev/github.com/anthropics/anthropic-sdk-go/v2">anthropic</a>.<a href="https://pkg.go.dev/github.com/anthropics/anthropic-sdk-go/v2#BetaManagedAgentsUnknownErrorObject">BetaManagedAgentsUnknownErrorObject</a>
- <a href="https://pkg.go.dev/github.com/anthropics/anthropic-sdk-go/v2">anthropic</a>.<a href="https://pkg.go.dev/github.com/anthropics/anthropic-sdk-go/v2#BetaManagedAgentsUnknownWorkflowRunErrorObject">BetaManagedAgentsUnknownWorkflowRunErrorObject</a>
- <a href="https://pkg.go.dev/github.com/anthropics/anthropic-sdk-go/v2">anthropic</a>.<a href="https://pkg.go.dev/github.com/anthropics/anthropic-sdk-go/v2#BetaManagedAgentsURLDocumentSource">BetaManagedAgentsURLDocumentSource</a>
- <a href="https://pkg.go.dev/github.com/anthropics/anthropic-sdk-go/v2">anthropic</a>.<a href="https://pkg.go.dev/github.com/anthropics/anthropic-sdk-go/v2#BetaManagedAgentsURLImageSource">BetaManagedAgentsURLImageSource</a>
- <a href="https://pkg.go.dev/github.com/anthropics/anthropic-sdk-go/v2">anthropic</a>.<a href="https://pkg.go.dev/github.com/anthropics/anthropic-sdk-go/v2#BetaManagedAgentsUserCustomToolResultEvent">BetaManagedAgentsUserCustomToolResultEvent</a>
- <a href="https://pkg.go.dev/github.com/anthropics/anthropic-sdk-go/v2">anthropic</a>.<a href="https://pkg.go.dev/github.com/anthropics/anthropic-sdk-go/v2#BetaManagedAgentsUserDefineOutcomeEvent">BetaManagedAgentsUserDefineOutcomeEvent</a>
- <a href="https://pkg.go.dev/github.com/anthropics/anthropic-sdk-go/v2">anthropic</a>.<a href="https://pkg.go.dev/github.com/anthropics/anthropic-sdk-go/v2#BetaManagedAgentsUserInterruptEvent">BetaManagedAgentsUserInterruptEvent</a>
- <a href="https://pkg.go.dev/github.com/anthropics/anthropic-sdk-go/v2">anthropic</a>.<a href="https://pkg.go.dev/github.com/anthropics/anthropic-sdk-go/v2#BetaManagedAgentsUserMessageEvent">BetaManagedAgentsUserMessageEvent</a>
- <a href="https://pkg.go.dev/github.com/anthropics/anthropic-sdk-go/v2">anthropic</a>.<a href="https://pkg.go.dev/github.com/anthropics/anthropic-sdk-go/v2#BetaManagedAgentsUserToolConfirmationEvent">BetaManagedAgentsUserToolConfirmationEvent</a>
- <a href="https://pkg.go.dev/github.com/anthropics/anthropic-sdk-go/v2">anthropic</a>.<a href="https://pkg.go.dev/github.com/anthropics/anthropic-sdk-go/v2#BetaManagedAgentsWorkflowRunCreatedEvent">BetaManagedAgentsWorkflowRunCreatedEvent</a>
- <a href="https://pkg.go.dev/github.com/anthropics/anthropic-sdk-go/v2">anthropic</a>.<a href="https://pkg.go.dev/github.com/anthropics/anthropic-sdk-go/v2#BetaManagedAgentsWorkflowRunErrorEvent">BetaManagedAgentsWorkflowRunErrorEvent</a>
- <a href="https://pkg.go.dev/github.com/anthropics/anthropic-sdk-go/v2">anthropic</a>.<a href="https://pkg.go.dev/github.com/anthropics/anthropic-sdk-go/v2#BetaManagedAgentsWorkflowRunErrorObjectUnion">BetaManagedAgentsWorkflowRunErrorObjectUnion</a>
- <a href="https://pkg.go.dev/github.com/anthropics/anthropic-sdk-go/v2">anthropic</a>.<a href="https://pkg.go.dev/github.com/anthropics/anthropic-sdk-go/v2#BetaManagedAgentsWorkflowRunPhase">BetaManagedAgentsWorkflowRunPhase</a>
- <a href="https://pkg.go.dev/github.com/anthropics/anthropic-sdk-go/v2">anthropic</a>.<a href="https://pkg.go.dev/github.com/anthropics/anthropic-sdk-go/v2#BetaManagedAgentsWorkflowRunPhaseEndedEvent">BetaManagedAgentsWorkflowRunPhaseEndedEvent</a>
- <a href="https://pkg.go.dev/github.com/anthropics/anthropic-sdk-go/v2">anthropic</a>.<a href="https://pkg.go.dev/github.com/anthropics/anthropic-sdk-go/v2#BetaManagedAgentsWorkflowRunPhaseStartedEvent">BetaManagedAgentsWorkflowRunPhaseStartedEvent</a>
- <a href="https://pkg.go.dev/github.com/anthropics/anthropic-sdk-go/v2">anthropic</a>.<a href="https://pkg.go.dev/github.com/anthropics/anthropic-sdk-go/v2#BetaManagedAgentsWorkflowRunResultUnion">BetaManagedAgentsWorkflowRunResultUnion</a>
- <a href="https://pkg.go.dev/github.com/anthropics/anthropic-sdk-go/v2">anthropic</a>.<a href="https://pkg.go.dev/github.com/anthropics/anthropic-sdk-go/v2#BetaManagedAgentsWorkflowRunResultCompleted">BetaManagedAgentsWorkflowRunResultCompleted</a>
- <a href="https://pkg.go.dev/github.com/anthropics/anthropic-sdk-go/v2">anthropic</a>.<a href="https://pkg.go.dev/github.com/anthropics/anthropic-sdk-go/v2#BetaManagedAgentsWorkflowRunResultErrorObject">BetaManagedAgentsWorkflowRunResultErrorObject</a>
- <a href="https://pkg.go.dev/github.com/anthropics/anthropic-sdk-go/v2">anthropic</a>.<a href="https://pkg.go.dev/github.com/anthropics/anthropic-sdk-go/v2#BetaManagedAgentsWorkflowRunResultStopped">BetaManagedAgentsWorkflowRunResultStopped</a>
- <a href="https://pkg.go.dev/github.com/anthropics/anthropic-sdk-go/v2">anthropic</a>.<a href="https://pkg.go.dev/github.com/anthropics/anthropic-sdk-go/v2#BetaManagedAgentsWorkflowRunStatusEndedEvent">BetaManagedAgentsWorkflowRunStatusEndedEvent</a>
- <a href="https://pkg.go.dev/github.com/anthropics/anthropic-sdk-go/v2">anthropic</a>.<a href="https://pkg.go.dev/github.com/anthropics/anthropic-sdk-go/v2#BetaManagedAgentsWorkflowRunStatusIdleEvent">BetaManagedAgentsWorkflowRunStatusIdleEvent</a>
- <a href="https://pkg.go.dev/github.com/anthropics/anthropic-sdk-go/v2">anthropic</a>.<a href="https://pkg.go.dev/github.com/anthropics/anthropic-sdk-go/v2#BetaManagedAgentsWorkflowRunStatusRunningEvent">BetaManagedAgentsWorkflowRunStatusRunningEvent</a>

Methods:

- <code title="get /v1/sessions/{session_id}/events">client.Beta.Sessions.Events.<a href="https://pkg.go.dev/github.com/anthropics/anthropic-sdk-go/v2#BetaSessionEventService.List">List</a>(ctx <a href="https://pkg.go.dev/context">context</a>.<a href="https://pkg.go.dev/context#Context">Context</a>, sessionID <a href="https://pkg.go.dev/builtin#string">string</a>, params <a href="https://pkg.go.dev/github.com/anthropics/anthropic-sdk-go/v2">anthropic</a>.<a href="https://pkg.go.dev/github.com/anthropics/anthropic-sdk-go/v2#BetaSessionEventListParams">BetaSessionEventListParams</a>) (\*<a href="https://pkg.go.dev/github.com/anthropics/anthropic-sdk-go/v2/packages/pagination">pagination</a>.<a href="https://pkg.go.dev/github.com/anthropics/anthropic-sdk-go/v2/packages/pagination#PageCursor">PageCursor</a>[<a href="https://pkg.go.dev/github.com/anthropics/anthropic-sdk-go/v2">anthropic</a>.<a href="https://pkg.go.dev/github.com/anthropics/anthropic-sdk-go/v2#BetaManagedAgentsSessionEventUnion">BetaManagedAgentsSessionEventUnion</a>], <a href="https://pkg.go.dev/builtin#error">error</a>)</code>
- <code title="post /v1/sessions/{session_id}/events">client.Beta.Sessions.Events.<a href="https://pkg.go.dev/github.com/anthropics/anthropic-sdk-go/v2#BetaSessionEventService.Send">Send</a>(ctx <a href="https://pkg.go.dev/context">context</a>.<a href="https://pkg.go.dev/context#Context">Context</a>, sessionID <a href="https://pkg.go.dev/builtin#string">string</a>, params <a href="https://pkg.go.dev/github.com/anthropics/anthropic-sdk-go/v2">anthropic</a>.<a href="https://pkg.go.dev/github.com/anthropics/anthropic-sdk-go/v2#BetaSessionEventSendParams">BetaSessionEventSendParams</a>) (\*<a href="https://pkg.go.dev/github.com/anthropics/anthropic-sdk-go/v2">anthropic</a>.<a href="https://pkg.go.dev/github.com/anthropics/anthropic-sdk-go/v2#BetaManagedAgentsSendSessionEvents">BetaManagedAgentsSendSessionEvents</a>, <a href="https://pkg.go.dev/builtin#error">error</a>)</code>
- <code title="get /v1/sessions/{session_id}/events/stream">client.Beta.Sessions.Events.<a href="https://pkg.go.dev/github.com/anthropics/anthropic-sdk-go/v2#BetaSessionEventService.StreamEvents">StreamEvents</a>(ctx <a href="https://pkg.go.dev/context">context</a>.<a href="https://pkg.go.dev/context#Context">Context</a>, sessionID <a href="https://pkg.go.dev/builtin#string">string</a>, params <a href="https://pkg.go.dev/github.com/anthropics/anthropic-sdk-go/v2">anthropic</a>.<a href="https://pkg.go.dev/github.com/anthropics/anthropic-sdk-go/v2#BetaSessionEventStreamParams">BetaSessionEventStreamParams</a>) \*<a href="https://pkg.go.dev/github.com/anthropics/anthropic-sdk-go/v2/packages/ssestream">ssestream</a>.<a href="https://pkg.go.dev/github.com/anthropics/anthropic-sdk-go/v2/packages/ssestream#Stream">Stream</a>[<a href="https://pkg.go.dev/github.com/anthropics/anthropic-sdk-go/v2">anthropic</a>.<a href="https://pkg.go.dev/github.com/anthropics/anthropic-sdk-go/v2#BetaManagedAgentsStreamSessionEventsUnion">BetaManagedAgentsStreamSessionEventsUnion</a>]</code>

### Resources

Response Types:

- <a href="https://pkg.go.dev/github.com/anthropics/anthropic-sdk-go/v2">anthropic</a>.<a href="https://pkg.go.dev/github.com/anthropics/anthropic-sdk-go/v2#BetaManagedAgentsDeleteSessionResource">BetaManagedAgentsDeleteSessionResource</a>
- <a href="https://pkg.go.dev/github.com/anthropics/anthropic-sdk-go/v2">anthropic</a>.<a href="https://pkg.go.dev/github.com/anthropics/anthropic-sdk-go/v2#BetaManagedAgentsFileResource">BetaManagedAgentsFileResource</a>
- <a href="https://pkg.go.dev/github.com/anthropics/anthropic-sdk-go/v2">anthropic</a>.<a href="https://pkg.go.dev/github.com/anthropics/anthropic-sdk-go/v2#BetaManagedAgentsGitHubRepositoryResource">BetaManagedAgentsGitHubRepositoryResource</a>
- <a href="https://pkg.go.dev/github.com/anthropics/anthropic-sdk-go/v2">anthropic</a>.<a href="https://pkg.go.dev/github.com/anthropics/anthropic-sdk-go/v2#BetaManagedAgentsMemoryStoreResource">BetaManagedAgentsMemoryStoreResource</a>
- <a href="https://pkg.go.dev/github.com/anthropics/anthropic-sdk-go/v2">anthropic</a>.<a href="https://pkg.go.dev/github.com/anthropics/anthropic-sdk-go/v2#BetaManagedAgentsSessionResourceUnion">BetaManagedAgentsSessionResourceUnion</a>
- <a href="https://pkg.go.dev/github.com/anthropics/anthropic-sdk-go/v2">anthropic</a>.<a href="https://pkg.go.dev/github.com/anthropics/anthropic-sdk-go/v2#BetaSessionResourceGetResponseUnion">BetaSessionResourceGetResponseUnion</a>
- <a href="https://pkg.go.dev/github.com/anthropics/anthropic-sdk-go/v2">anthropic</a>.<a href="https://pkg.go.dev/github.com/anthropics/anthropic-sdk-go/v2#BetaSessionResourceUpdateResponseUnion">BetaSessionResourceUpdateResponseUnion</a>

Methods:

- <code title="get /v1/sessions/{session_id}/resources/{resource_id}">client.Beta.Sessions.Resources.<a href="https://pkg.go.dev/github.com/anthropics/anthropic-sdk-go/v2#BetaSessionResourceService.Get">Get</a>(ctx <a href="https://pkg.go.dev/context">context</a>.<a href="https://pkg.go.dev/context#Context">Context</a>, resourceID <a href="https://pkg.go.dev/builtin#string">string</a>, params <a href="https://pkg.go.dev/github.com/anthropics/anthropic-sdk-go/v2">anthropic</a>.<a href="https://pkg.go.dev/github.com/anthropics/anthropic-sdk-go/v2#BetaSessionResourceGetParams">BetaSessionResourceGetParams</a>) (\*<a href="https://pkg.go.dev/github.com/anthropics/anthropic-sdk-go/v2">anthropic</a>.<a href="https://pkg.go.dev/github.com/anthropics/anthropic-sdk-go/v2#BetaSessionResourceGetResponseUnion">BetaSessionResourceGetResponseUnion</a>, <a href="https://pkg.go.dev/builtin#error">error</a>)</code>
- <code title="post /v1/sessions/{session_id}/resources/{resource_id}">client.Beta.Sessions.Resources.<a href="https://pkg.go.dev/github.com/anthropics/anthropic-sdk-go/v2#BetaSessionResourceService.Update">Update</a>(ctx <a href="https://pkg.go.dev/context">context</a>.<a href="https://pkg.go.dev/context#Context">Context</a>, resourceID <a href="https://pkg.go.dev/builtin#string">string</a>, params <a href="https://pkg.go.dev/github.com/anthropics/anthropic-sdk-go/v2">anthropic</a>.<a href="https://pkg.go.dev/github.com/anthropics/anthropic-sdk-go/v2#BetaSessionResourceUpdateParams">BetaSessionResourceUpdateParams</a>) (\*<a href="https://pkg.go.dev/github.com/anthropics/anthropic-sdk-go/v2">anthropic</a>.<a href="https://pkg.go.dev/github.com/anthropics/anthropic-sdk-go/v2#BetaSessionResourceUpdateResponseUnion">BetaSessionResourceUpdateResponseUnion</a>, <a href="https://pkg.go.dev/builtin#error">error</a>)</code>
- <code title="get /v1/sessions/{session_id}/resources">client.Beta.Sessions.Resources.<a href="https://pkg.go.dev/github.com/anthropics/anthropic-sdk-go/v2#BetaSessionResourceService.List">List</a>(ctx <a href="https://pkg.go.dev/context">context</a>.<a href="https://pkg.go.dev/context#Context">Context</a>, sessionID <a href="https://pkg.go.dev/builtin#string">string</a>, params <a href="https://pkg.go.dev/github.com/anthropics/anthropic-sdk-go/v2">anthropic</a>.<a href="https://pkg.go.dev/github.com/anthropics/anthropic-sdk-go/v2#BetaSessionResourceListParams">BetaSessionResourceListParams</a>) (\*<a href="https://pkg.go.dev/github.com/anthropics/anthropic-sdk-go/v2/packages/pagination">pagination</a>.<a href="https://pkg.go.dev/github.com/anthropics/anthropic-sdk-go/v2/packages/pagination#PageCursor">PageCursor</a>[<a href="https://pkg.go.dev/github.com/anthropics/anthropic-sdk-go/v2">anthropic</a>.<a href="https://pkg.go.dev/github.com/anthropics/anthropic-sdk-go/v2#BetaManagedAgentsSessionResourceUnion">BetaManagedAgentsSessionResourceUnion</a>], <a href="https://pkg.go.dev/builtin#error">error</a>)</code>
- <code title="delete /v1/sessions/{session_id}/resources/{resource_id}">client.Beta.Sessions.Resources.<a href="https://pkg.go.dev/github.com/anthropics/anthropic-sdk-go/v2#BetaSessionResourceService.Delete">Delete</a>(ctx <a href="https://pkg.go.dev/context">context</a>.<a href="https://pkg.go.dev/context#Context">Context</a>, resourceID <a href="https://pkg.go.dev/builtin#string">string</a>, params <a href="https://pkg.go.dev/github.com/anthropics/anthropic-sdk-go/v2">anthropic</a>.<a href="https://pkg.go.dev/github.com/anthropics/anthropic-sdk-go/v2#BetaSessionResourceDeleteParams">BetaSessionResourceDeleteParams</a>) (\*<a href="https://pkg.go.dev/github.com/anthropics/anthropic-sdk-go/v2">anthropic</a>.<a href="https://pkg.go.dev/github.com/anthropics/anthropic-sdk-go/v2#BetaManagedAgentsDeleteSessionResource">BetaManagedAgentsDeleteSessionResource</a>, <a href="https://pkg.go.dev/builtin#error">error</a>)</code>
- <code title="post /v1/sessions/{session_id}/resources">client.Beta.Sessions.Resources.<a href="https://pkg.go.dev/github.com/anthropics/anthropic-sdk-go/v2#BetaSessionResourceService.Add">Add</a>(ctx <a href="https://pkg.go.dev/context">context</a>.<a href="https://pkg.go.dev/context#Context">Context</a>, sessionID <a href="https://pkg.go.dev/builtin#string">string</a>, params <a href="https://pkg.go.dev/github.com/anthropics/anthropic-sdk-go/v2">anthropic</a>.<a href="https://pkg.go.dev/github.com/anthropics/anthropic-sdk-go/v2#BetaSessionResourceAddParams">BetaSessionResourceAddParams</a>) (\*<a href="https://pkg.go.dev/github.com/anthropics/anthropic-sdk-go/v2">anthropic</a>.<a href="https://pkg.go.dev/github.com/anthropics/anthropic-sdk-go/v2#BetaManagedAgentsFileResource">BetaManagedAgentsFileResource</a>, <a href="https://pkg.go.dev/builtin#error">error</a>)</code>

### Threads

Params Types:

- <a href="https://pkg.go.dev/github.com/anthropics/anthropic-sdk-go/v2">anthropic</a>.<a href="https://pkg.go.dev/github.com/anthropics/anthropic-sdk-go/v2#BetaManagedAgentsSessionThreadStatus">BetaManagedAgentsSessionThreadStatus</a>

Response Types:

- <a href="https://pkg.go.dev/github.com/anthropics/anthropic-sdk-go/v2">anthropic</a>.<a href="https://pkg.go.dev/github.com/anthropics/anthropic-sdk-go/v2#BetaManagedAgentsInlineAgent">BetaManagedAgentsInlineAgent</a>
- <a href="https://pkg.go.dev/github.com/anthropics/anthropic-sdk-go/v2">anthropic</a>.<a href="https://pkg.go.dev/github.com/anthropics/anthropic-sdk-go/v2#BetaManagedAgentsSessionThread">BetaManagedAgentsSessionThread</a>
- <a href="https://pkg.go.dev/github.com/anthropics/anthropic-sdk-go/v2">anthropic</a>.<a href="https://pkg.go.dev/github.com/anthropics/anthropic-sdk-go/v2#BetaManagedAgentsSessionThreadStats">BetaManagedAgentsSessionThreadStats</a>
- <a href="https://pkg.go.dev/github.com/anthropics/anthropic-sdk-go/v2">anthropic</a>.<a href="https://pkg.go.dev/github.com/anthropics/anthropic-sdk-go/v2#BetaManagedAgentsSessionThreadStatus">BetaManagedAgentsSessionThreadStatus</a>
- <a href="https://pkg.go.dev/github.com/anthropics/anthropic-sdk-go/v2">anthropic</a>.<a href="https://pkg.go.dev/github.com/anthropics/anthropic-sdk-go/v2#BetaManagedAgentsSessionThreadUsage">BetaManagedAgentsSessionThreadUsage</a>
- <a href="https://pkg.go.dev/github.com/anthropics/anthropic-sdk-go/v2">anthropic</a>.<a href="https://pkg.go.dev/github.com/anthropics/anthropic-sdk-go/v2#BetaManagedAgentsStreamSessionThreadEventsUnion">BetaManagedAgentsStreamSessionThreadEventsUnion</a>

Methods:

- <code title="get /v1/sessions/{session_id}/threads/{thread_id}">client.Beta.Sessions.Threads.<a href="https://pkg.go.dev/github.com/anthropics/anthropic-sdk-go/v2#BetaSessionThreadService.Get">Get</a>(ctx <a href="https://pkg.go.dev/context">context</a>.<a href="https://pkg.go.dev/context#Context">Context</a>, threadID <a href="https://pkg.go.dev/builtin#string">string</a>, params <a href="https://pkg.go.dev/github.com/anthropics/anthropic-sdk-go/v2">anthropic</a>.<a href="https://pkg.go.dev/github.com/anthropics/anthropic-sdk-go/v2#BetaSessionThreadGetParams">BetaSessionThreadGetParams</a>) (\*<a href="https://pkg.go.dev/github.com/anthropics/anthropic-sdk-go/v2">anthropic</a>.<a href="https://pkg.go.dev/github.com/anthropics/anthropic-sdk-go/v2#BetaManagedAgentsSessionThread">BetaManagedAgentsSessionThread</a>, <a href="https://pkg.go.dev/builtin#error">error</a>)</code>
- <code title="get /v1/sessions/{session_id}/threads">client.Beta.Sessions.Threads.<a href="https://pkg.go.dev/github.com/anthropics/anthropic-sdk-go/v2#BetaSessionThreadService.List">List</a>(ctx <a href="https://pkg.go.dev/context">context</a>.<a href="https://pkg.go.dev/context#Context">Context</a>, sessionID <a href="https://pkg.go.dev/builtin#string">string</a>, params <a href="https://pkg.go.dev/github.com/anthropics/anthropic-sdk-go/v2">anthropic</a>.<a href="https://pkg.go.dev/github.com/anthropics/anthropic-sdk-go/v2#BetaSessionThreadListParams">BetaSessionThreadListParams</a>) (\*<a href="https://pkg.go.dev/github.com/anthropics/anthropic-sdk-go/v2/packages/pagination">pagination</a>.<a href="https://pkg.go.dev/github.com/anthropics/anthropic-sdk-go/v2/packages/pagination#PageCursor">PageCursor</a>[<a href="https://pkg.go.dev/github.com/anthropics/anthropic-sdk-go/v2">anthropic</a>.<a href="https://pkg.go.dev/github.com/anthropics/anthropic-sdk-go/v2#BetaManagedAgentsSessionThread">BetaManagedAgentsSessionThread</a>], <a href="https://pkg.go.dev/builtin#error">error</a>)</code>
- <code title="post /v1/sessions/{session_id}/threads/{thread_id}/archive">client.Beta.Sessions.Threads.<a href="https://pkg.go.dev/github.com/anthropics/anthropic-sdk-go/v2#BetaSessionThreadService.Archive">Archive</a>(ctx <a href="https://pkg.go.dev/context">context</a>.<a href="https://pkg.go.dev/context#Context">Context</a>, threadID <a href="https://pkg.go.dev/builtin#string">string</a>, params <a href="https://pkg.go.dev/github.com/anthropics/anthropic-sdk-go/v2">anthropic</a>.<a href="https://pkg.go.dev/github.com/anthropics/anthropic-sdk-go/v2#BetaSessionThreadArchiveParams">BetaSessionThreadArchiveParams</a>) (\*<a href="https://pkg.go.dev/github.com/anthropics/anthropic-sdk-go/v2">anthropic</a>.<a href="https://pkg.go.dev/github.com/anthropics/anthropic-sdk-go/v2#BetaManagedAgentsSessionThread">BetaManagedAgentsSessionThread</a>, <a href="https://pkg.go.dev/builtin#error">error</a>)</code>

#### Events

Methods:

- <code title="get /v1/sessions/{session_id}/threads/{thread_id}/events">client.Beta.Sessions.Threads.Events.<a href="https://pkg.go.dev/github.com/anthropics/anthropic-sdk-go/v2#BetaSessionThreadEventService.List">List</a>(ctx <a href="https://pkg.go.dev/context">context</a>.<a href="https://pkg.go.dev/context#Context">Context</a>, threadID <a href="https://pkg.go.dev/builtin#string">string</a>, params <a href="https://pkg.go.dev/github.com/anthropics/anthropic-sdk-go/v2">anthropic</a>.<a href="https://pkg.go.dev/github.com/anthropics/anthropic-sdk-go/v2#BetaSessionThreadEventListParams">BetaSessionThreadEventListParams</a>) (\*<a href="https://pkg.go.dev/github.com/anthropics/anthropic-sdk-go/v2/packages/pagination">pagination</a>.<a href="https://pkg.go.dev/github.com/anthropics/anthropic-sdk-go/v2/packages/pagination#PageCursor">PageCursor</a>[<a href="https://pkg.go.dev/github.com/anthropics/anthropic-sdk-go/v2">anthropic</a>.<a href="https://pkg.go.dev/github.com/anthropics/anthropic-sdk-go/v2#BetaManagedAgentsSessionEventUnion">BetaManagedAgentsSessionEventUnion</a>], <a href="https://pkg.go.dev/builtin#error">error</a>)</code>
- <code title="get /v1/sessions/{session_id}/threads/{thread_id}/stream">client.Beta.Sessions.Threads.Events.<a href="https://pkg.go.dev/github.com/anthropics/anthropic-sdk-go/v2#BetaSessionThreadEventService.StreamEvents">StreamEvents</a>(ctx <a href="https://pkg.go.dev/context">context</a>.<a href="https://pkg.go.dev/context#Context">Context</a>, threadID <a href="https://pkg.go.dev/builtin#string">string</a>, params <a href="https://pkg.go.dev/github.com/anthropics/anthropic-sdk-go/v2">anthropic</a>.<a href="https://pkg.go.dev/github.com/anthropics/anthropic-sdk-go/v2#BetaSessionThreadEventStreamParams">BetaSessionThreadEventStreamParams</a>) \*<a href="https://pkg.go.dev/github.com/anthropics/anthropic-sdk-go/v2/packages/ssestream">ssestream</a>.<a href="https://pkg.go.dev/github.com/anthropics/anthropic-sdk-go/v2/packages/ssestream#Stream">Stream</a>[<a href="https://pkg.go.dev/github.com/anthropics/anthropic-sdk-go/v2">anthropic</a>.<a href="https://pkg.go.dev/github.com/anthropics/anthropic-sdk-go/v2#BetaManagedAgentsStreamSessionThreadEventsUnion">BetaManagedAgentsStreamSessionThreadEventsUnion</a>]</code>

## Deployments

Params Types:

- <a href="https://pkg.go.dev/github.com/anthropics/anthropic-sdk-go/v2">anthropic</a>.<a href="https://pkg.go.dev/github.com/anthropics/anthropic-sdk-go/v2#BetaManagedAgentsDeploymentInitialEventParamsUnion">BetaManagedAgentsDeploymentInitialEventParamsUnion</a>
- <a href="https://pkg.go.dev/github.com/anthropics/anthropic-sdk-go/v2">anthropic</a>.<a href="https://pkg.go.dev/github.com/anthropics/anthropic-sdk-go/v2#BetaManagedAgentsDeploymentStatus">BetaManagedAgentsDeploymentStatus</a>
- <a href="https://pkg.go.dev/github.com/anthropics/anthropic-sdk-go/v2">anthropic</a>.<a href="https://pkg.go.dev/github.com/anthropics/anthropic-sdk-go/v2#BetaManagedAgentsScheduleParams">BetaManagedAgentsScheduleParams</a>

Response Types:

- <a href="https://pkg.go.dev/github.com/anthropics/anthropic-sdk-go/v2">anthropic</a>.<a href="https://pkg.go.dev/github.com/anthropics/anthropic-sdk-go/v2#BetaManagedAgentsAgentArchivedDeploymentPausedReasonErrorObject">BetaManagedAgentsAgentArchivedDeploymentPausedReasonErrorObject</a>
- <a href="https://pkg.go.dev/github.com/anthropics/anthropic-sdk-go/v2">anthropic</a>.<a href="https://pkg.go.dev/github.com/anthropics/anthropic-sdk-go/v2#BetaManagedAgentsDeployment">BetaManagedAgentsDeployment</a>
- <a href="https://pkg.go.dev/github.com/anthropics/anthropic-sdk-go/v2">anthropic</a>.<a href="https://pkg.go.dev/github.com/anthropics/anthropic-sdk-go/v2#BetaManagedAgentsDeploymentInitialEventUnion">BetaManagedAgentsDeploymentInitialEventUnion</a>
- <a href="https://pkg.go.dev/github.com/anthropics/anthropic-sdk-go/v2">anthropic</a>.<a href="https://pkg.go.dev/github.com/anthropics/anthropic-sdk-go/v2#BetaManagedAgentsDeploymentPausedReasonUnion">BetaManagedAgentsDeploymentPausedReasonUnion</a>
- <a href="https://pkg.go.dev/github.com/anthropics/anthropic-sdk-go/v2">anthropic</a>.<a href="https://pkg.go.dev/github.com/anthropics/anthropic-sdk-go/v2#BetaManagedAgentsDeploymentPausedReasonErrorObjectUnion">BetaManagedAgentsDeploymentPausedReasonErrorObjectUnion</a>
- <a href="https://pkg.go.dev/github.com/anthropics/anthropic-sdk-go/v2">anthropic</a>.<a href="https://pkg.go.dev/github.com/anthropics/anthropic-sdk-go/v2#BetaManagedAgentsDeploymentStatus">BetaManagedAgentsDeploymentStatus</a>
- <a href="https://pkg.go.dev/github.com/anthropics/anthropic-sdk-go/v2">anthropic</a>.<a href="https://pkg.go.dev/github.com/anthropics/anthropic-sdk-go/v2#BetaManagedAgentsDeploymentSystemMessageEvent">BetaManagedAgentsDeploymentSystemMessageEvent</a>
- <a href="https://pkg.go.dev/github.com/anthropics/anthropic-sdk-go/v2">anthropic</a>.<a href="https://pkg.go.dev/github.com/anthropics/anthropic-sdk-go/v2#BetaManagedAgentsDeploymentUserDefineOutcomeEvent">BetaManagedAgentsDeploymentUserDefineOutcomeEvent</a>
- <a href="https://pkg.go.dev/github.com/anthropics/anthropic-sdk-go/v2">anthropic</a>.<a href="https://pkg.go.dev/github.com/anthropics/anthropic-sdk-go/v2#BetaManagedAgentsDeploymentUserMessageEvent">BetaManagedAgentsDeploymentUserMessageEvent</a>
- <a href="https://pkg.go.dev/github.com/anthropics/anthropic-sdk-go/v2">anthropic</a>.<a href="https://pkg.go.dev/github.com/anthropics/anthropic-sdk-go/v2#BetaManagedAgentsEnvironmentArchivedDeploymentPausedReasonErrorObject">BetaManagedAgentsEnvironmentArchivedDeploymentPausedReasonErrorObject</a>
- <a href="https://pkg.go.dev/github.com/anthropics/anthropic-sdk-go/v2">anthropic</a>.<a href="https://pkg.go.dev/github.com/anthropics/anthropic-sdk-go/v2#BetaManagedAgentsEnvironmentNotFoundDeploymentPausedReasonErrorObject">BetaManagedAgentsEnvironmentNotFoundDeploymentPausedReasonErrorObject</a>
- <a href="https://pkg.go.dev/github.com/anthropics/anthropic-sdk-go/v2">anthropic</a>.<a href="https://pkg.go.dev/github.com/anthropics/anthropic-sdk-go/v2#BetaManagedAgentsErrorDeploymentPausedReason">BetaManagedAgentsErrorDeploymentPausedReason</a>
- <a href="https://pkg.go.dev/github.com/anthropics/anthropic-sdk-go/v2">anthropic</a>.<a href="https://pkg.go.dev/github.com/anthropics/anthropic-sdk-go/v2#BetaManagedAgentsFileNotFoundDeploymentPausedReasonErrorObject">BetaManagedAgentsFileNotFoundDeploymentPausedReasonErrorObject</a>
- <a href="https://pkg.go.dev/github.com/anthropics/anthropic-sdk-go/v2">anthropic</a>.<a href="https://pkg.go.dev/github.com/anthropics/anthropic-sdk-go/v2#BetaManagedAgentsFileResourceConfig">BetaManagedAgentsFileResourceConfig</a>
- <a href="https://pkg.go.dev/github.com/anthropics/anthropic-sdk-go/v2">anthropic</a>.<a href="https://pkg.go.dev/github.com/anthropics/anthropic-sdk-go/v2#BetaManagedAgentsGitHubRepositoryResourceConfig">BetaManagedAgentsGitHubRepositoryResourceConfig</a>
- <a href="https://pkg.go.dev/github.com/anthropics/anthropic-sdk-go/v2">anthropic</a>.<a href="https://pkg.go.dev/github.com/anthropics/anthropic-sdk-go/v2#BetaManagedAgentsManualDeploymentPausedReason">BetaManagedAgentsManualDeploymentPausedReason</a>
- <a href="https://pkg.go.dev/github.com/anthropics/anthropic-sdk-go/v2">anthropic</a>.<a href="https://pkg.go.dev/github.com/anthropics/anthropic-sdk-go/v2#BetaManagedAgentsMCPEgressBlockedDeploymentPausedReasonErrorObject">BetaManagedAgentsMCPEgressBlockedDeploymentPausedReasonErrorObject</a>
- <a href="https://pkg.go.dev/github.com/anthropics/anthropic-sdk-go/v2">anthropic</a>.<a href="https://pkg.go.dev/github.com/anthropics/anthropic-sdk-go/v2#BetaManagedAgentsMemoryStoreArchivedDeploymentPausedReasonErrorObject">BetaManagedAgentsMemoryStoreArchivedDeploymentPausedReasonErrorObject</a>
- <a href="https://pkg.go.dev/github.com/anthropics/anthropic-sdk-go/v2">anthropic</a>.<a href="https://pkg.go.dev/github.com/anthropics/anthropic-sdk-go/v2#BetaManagedAgentsMemoryStoreResourceConfig">BetaManagedAgentsMemoryStoreResourceConfig</a>
- <a href="https://pkg.go.dev/github.com/anthropics/anthropic-sdk-go/v2">anthropic</a>.<a href="https://pkg.go.dev/github.com/anthropics/anthropic-sdk-go/v2#BetaManagedAgentsOrganizationDisabledDeploymentPausedReasonErrorObject">BetaManagedAgentsOrganizationDisabledDeploymentPausedReasonErrorObject</a>
- <a href="https://pkg.go.dev/github.com/anthropics/anthropic-sdk-go/v2">anthropic</a>.<a href="https://pkg.go.dev/github.com/anthropics/anthropic-sdk-go/v2#BetaManagedAgentsSchedule">BetaManagedAgentsSchedule</a>
- <a href="https://pkg.go.dev/github.com/anthropics/anthropic-sdk-go/v2">anthropic</a>.<a href="https://pkg.go.dev/github.com/anthropics/anthropic-sdk-go/v2#BetaManagedAgentsSelfHostedResourcesUnsupportedDeploymentPausedReasonErrorObject">BetaManagedAgentsSelfHostedResourcesUnsupportedDeploymentPausedReasonErrorObject</a>
- <a href="https://pkg.go.dev/github.com/anthropics/anthropic-sdk-go/v2">anthropic</a>.<a href="https://pkg.go.dev/github.com/anthropics/anthropic-sdk-go/v2#BetaManagedAgentsSessionResourceConfigUnion">BetaManagedAgentsSessionResourceConfigUnion</a>
- <a href="https://pkg.go.dev/github.com/anthropics/anthropic-sdk-go/v2">anthropic</a>.<a href="https://pkg.go.dev/github.com/anthropics/anthropic-sdk-go/v2#BetaManagedAgentsSessionResourceNotFoundDeploymentPausedReasonErrorObject">BetaManagedAgentsSessionResourceNotFoundDeploymentPausedReasonErrorObject</a>
- <a href="https://pkg.go.dev/github.com/anthropics/anthropic-sdk-go/v2">anthropic</a>.<a href="https://pkg.go.dev/github.com/anthropics/anthropic-sdk-go/v2#BetaManagedAgentsSkillNotFoundDeploymentPausedReasonErrorObject">BetaManagedAgentsSkillNotFoundDeploymentPausedReasonErrorObject</a>
- <a href="https://pkg.go.dev/github.com/anthropics/anthropic-sdk-go/v2">anthropic</a>.<a href="https://pkg.go.dev/github.com/anthropics/anthropic-sdk-go/v2#BetaManagedAgentsUnknownDeploymentPausedReasonErrorObject">BetaManagedAgentsUnknownDeploymentPausedReasonErrorObject</a>
- <a href="https://pkg.go.dev/github.com/anthropics/anthropic-sdk-go/v2">anthropic</a>.<a href="https://pkg.go.dev/github.com/anthropics/anthropic-sdk-go/v2#BetaManagedAgentsVaultArchivedDeploymentPausedReasonErrorObject">BetaManagedAgentsVaultArchivedDeploymentPausedReasonErrorObject</a>
- <a href="https://pkg.go.dev/github.com/anthropics/anthropic-sdk-go/v2">anthropic</a>.<a href="https://pkg.go.dev/github.com/anthropics/anthropic-sdk-go/v2#BetaManagedAgentsVaultNotFoundDeploymentPausedReasonErrorObject">BetaManagedAgentsVaultNotFoundDeploymentPausedReasonErrorObject</a>
- <a href="https://pkg.go.dev/github.com/anthropics/anthropic-sdk-go/v2">anthropic</a>.<a href="https://pkg.go.dev/github.com/anthropics/anthropic-sdk-go/v2#BetaManagedAgentsWorkspaceArchivedDeploymentPausedReasonErrorObject">BetaManagedAgentsWorkspaceArchivedDeploymentPausedReasonErrorObject</a>

Methods:

- <code title="post /v1/deployments">client.Beta.Deployments.<a href="https://pkg.go.dev/github.com/anthropics/anthropic-sdk-go/v2#BetaDeploymentService.New">New</a>(ctx <a href="https://pkg.go.dev/context">context</a>.<a href="https://pkg.go.dev/context#Context">Context</a>, params <a href="https://pkg.go.dev/github.com/anthropics/anthropic-sdk-go/v2">anthropic</a>.<a href="https://pkg.go.dev/github.com/anthropics/anthropic-sdk-go/v2#BetaDeploymentNewParams">BetaDeploymentNewParams</a>) (\*<a href="https://pkg.go.dev/github.com/anthropics/anthropic-sdk-go/v2">anthropic</a>.<a href="https://pkg.go.dev/github.com/anthropics/anthropic-sdk-go/v2#BetaManagedAgentsDeployment">BetaManagedAgentsDeployment</a>, <a href="https://pkg.go.dev/builtin#error">error</a>)</code>
- <code title="get /v1/deployments/{deployment_id}">client.Beta.Deployments.<a href="https://pkg.go.dev/github.com/anthropics/anthropic-sdk-go/v2#BetaDeploymentService.Get">Get</a>(ctx <a href="https://pkg.go.dev/context">context</a>.<a href="https://pkg.go.dev/context#Context">Context</a>, deploymentID <a href="https://pkg.go.dev/builtin#string">string</a>, query <a href="https://pkg.go.dev/github.com/anthropics/anthropic-sdk-go/v2">anthropic</a>.<a href="https://pkg.go.dev/github.com/anthropics/anthropic-sdk-go/v2#BetaDeploymentGetParams">BetaDeploymentGetParams</a>) (\*<a href="https://pkg.go.dev/github.com/anthropics/anthropic-sdk-go/v2">anthropic</a>.<a href="https://pkg.go.dev/github.com/anthropics/anthropic-sdk-go/v2#BetaManagedAgentsDeployment">BetaManagedAgentsDeployment</a>, <a href="https://pkg.go.dev/builtin#error">error</a>)</code>
- <code title="post /v1/deployments/{deployment_id}">client.Beta.Deployments.<a href="https://pkg.go.dev/github.com/anthropics/anthropic-sdk-go/v2#BetaDeploymentService.Update">Update</a>(ctx <a href="https://pkg.go.dev/context">context</a>.<a href="https://pkg.go.dev/context#Context">Context</a>, deploymentID <a href="https://pkg.go.dev/builtin#string">string</a>, params <a href="https://pkg.go.dev/github.com/anthropics/anthropic-sdk-go/v2">anthropic</a>.<a href="https://pkg.go.dev/github.com/anthropics/anthropic-sdk-go/v2#BetaDeploymentUpdateParams">BetaDeploymentUpdateParams</a>) (\*<a href="https://pkg.go.dev/github.com/anthropics/anthropic-sdk-go/v2">anthropic</a>.<a href="https://pkg.go.dev/github.com/anthropics/anthropic-sdk-go/v2#BetaManagedAgentsDeployment">BetaManagedAgentsDeployment</a>, <a href="https://pkg.go.dev/builtin#error">error</a>)</code>
- <code title="get /v1/deployments">client.Beta.Deployments.<a href="https://pkg.go.dev/github.com/anthropics/anthropic-sdk-go/v2#BetaDeploymentService.List">List</a>(ctx <a href="https://pkg.go.dev/context">context</a>.<a href="https://pkg.go.dev/context#Context">Context</a>, params <a href="https://pkg.go.dev/github.com/anthropics/anthropic-sdk-go/v2">anthropic</a>.<a href="https://pkg.go.dev/github.com/anthropics/anthropic-sdk-go/v2#BetaDeploymentListParams">BetaDeploymentListParams</a>) (\*<a href="https://pkg.go.dev/github.com/anthropics/anthropic-sdk-go/v2/packages/pagination">pagination</a>.<a href="https://pkg.go.dev/github.com/anthropics/anthropic-sdk-go/v2/packages/pagination#PageCursor">PageCursor</a>[<a href="https://pkg.go.dev/github.com/anthropics/anthropic-sdk-go/v2">anthropic</a>.<a href="https://pkg.go.dev/github.com/anthropics/anthropic-sdk-go/v2#BetaManagedAgentsDeployment">BetaManagedAgentsDeployment</a>], <a href="https://pkg.go.dev/builtin#error">error</a>)</code>
- <code title="post /v1/deployments/{deployment_id}/archive">client.Beta.Deployments.<a href="https://pkg.go.dev/github.com/anthropics/anthropic-sdk-go/v2#BetaDeploymentService.Archive">Archive</a>(ctx <a href="https://pkg.go.dev/context">context</a>.<a href="https://pkg.go.dev/context#Context">Context</a>, deploymentID <a href="https://pkg.go.dev/builtin#string">string</a>, body <a href="https://pkg.go.dev/github.com/anthropics/anthropic-sdk-go/v2">anthropic</a>.<a href="https://pkg.go.dev/github.com/anthropics/anthropic-sdk-go/v2#BetaDeploymentArchiveParams">BetaDeploymentArchiveParams</a>) (\*<a href="https://pkg.go.dev/github.com/anthropics/anthropic-sdk-go/v2">anthropic</a>.<a href="https://pkg.go.dev/github.com/anthropics/anthropic-sdk-go/v2#BetaManagedAgentsDeployment">BetaManagedAgentsDeployment</a>, <a href="https://pkg.go.dev/builtin#error">error</a>)</code>
- <code title="post /v1/deployments/{deployment_id}/pause">client.Beta.Deployments.<a href="https://pkg.go.dev/github.com/anthropics/anthropic-sdk-go/v2#BetaDeploymentService.Pause">Pause</a>(ctx <a href="https://pkg.go.dev/context">context</a>.<a href="https://pkg.go.dev/context#Context">Context</a>, deploymentID <a href="https://pkg.go.dev/builtin#string">string</a>, body <a href="https://pkg.go.dev/github.com/anthropics/anthropic-sdk-go/v2">anthropic</a>.<a href="https://pkg.go.dev/github.com/anthropics/anthropic-sdk-go/v2#BetaDeploymentPauseParams">BetaDeploymentPauseParams</a>) (\*<a href="https://pkg.go.dev/github.com/anthropics/anthropic-sdk-go/v2">anthropic</a>.<a href="https://pkg.go.dev/github.com/anthropics/anthropic-sdk-go/v2#BetaManagedAgentsDeployment">BetaManagedAgentsDeployment</a>, <a href="https://pkg.go.dev/builtin#error">error</a>)</code>
- <code title="post /v1/deployments/{deployment_id}/run">client.Beta.Deployments.<a href="https://pkg.go.dev/github.com/anthropics/anthropic-sdk-go/v2#BetaDeploymentService.Run">Run</a>(ctx <a href="https://pkg.go.dev/context">context</a>.<a href="https://pkg.go.dev/context#Context">Context</a>, deploymentID <a href="https://pkg.go.dev/builtin#string">string</a>, body <a href="https://pkg.go.dev/github.com/anthropics/anthropic-sdk-go/v2">anthropic</a>.<a href="https://pkg.go.dev/github.com/anthropics/anthropic-sdk-go/v2#BetaDeploymentRunParams">BetaDeploymentRunParams</a>) (\*<a href="https://pkg.go.dev/github.com/anthropics/anthropic-sdk-go/v2">anthropic</a>.<a href="https://pkg.go.dev/github.com/anthropics/anthropic-sdk-go/v2#BetaManagedAgentsDeploymentRun">BetaManagedAgentsDeploymentRun</a>, <a href="https://pkg.go.dev/builtin#error">error</a>)</code>
- <code title="post /v1/deployments/{deployment_id}/unpause">client.Beta.Deployments.<a href="https://pkg.go.dev/github.com/anthropics/anthropic-sdk-go/v2#BetaDeploymentService.Unpause">Unpause</a>(ctx <a href="https://pkg.go.dev/context">context</a>.<a href="https://pkg.go.dev/context#Context">Context</a>, deploymentID <a href="https://pkg.go.dev/builtin#string">string</a>, body <a href="https://pkg.go.dev/github.com/anthropics/anthropic-sdk-go/v2">anthropic</a>.<a href="https://pkg.go.dev/github.com/anthropics/anthropic-sdk-go/v2#BetaDeploymentUnpauseParams">BetaDeploymentUnpauseParams</a>) (\*<a href="https://pkg.go.dev/github.com/anthropics/anthropic-sdk-go/v2">anthropic</a>.<a href="https://pkg.go.dev/github.com/anthropics/anthropic-sdk-go/v2#BetaManagedAgentsDeployment">BetaManagedAgentsDeployment</a>, <a href="https://pkg.go.dev/builtin#error">error</a>)</code>

## DeploymentRuns

Params Types:

- <a href="https://pkg.go.dev/github.com/anthropics/anthropic-sdk-go/v2">anthropic</a>.<a href="https://pkg.go.dev/github.com/anthropics/anthropic-sdk-go/v2#BetaManagedAgentsTriggerType">BetaManagedAgentsTriggerType</a>

Response Types:

- <a href="https://pkg.go.dev/github.com/anthropics/anthropic-sdk-go/v2">anthropic</a>.<a href="https://pkg.go.dev/github.com/anthropics/anthropic-sdk-go/v2#BetaManagedAgentsAgentArchivedRunErrorObject">BetaManagedAgentsAgentArchivedRunErrorObject</a>
- <a href="https://pkg.go.dev/github.com/anthropics/anthropic-sdk-go/v2">anthropic</a>.<a href="https://pkg.go.dev/github.com/anthropics/anthropic-sdk-go/v2#BetaManagedAgentsDeploymentRun">BetaManagedAgentsDeploymentRun</a>
- <a href="https://pkg.go.dev/github.com/anthropics/anthropic-sdk-go/v2">anthropic</a>.<a href="https://pkg.go.dev/github.com/anthropics/anthropic-sdk-go/v2#BetaManagedAgentsEnvironmentArchivedRunErrorObject">BetaManagedAgentsEnvironmentArchivedRunErrorObject</a>
- <a href="https://pkg.go.dev/github.com/anthropics/anthropic-sdk-go/v2">anthropic</a>.<a href="https://pkg.go.dev/github.com/anthropics/anthropic-sdk-go/v2#BetaManagedAgentsEnvironmentNotFoundRunErrorObject">BetaManagedAgentsEnvironmentNotFoundRunErrorObject</a>
- <a href="https://pkg.go.dev/github.com/anthropics/anthropic-sdk-go/v2">anthropic</a>.<a href="https://pkg.go.dev/github.com/anthropics/anthropic-sdk-go/v2#BetaManagedAgentsFileNotFoundRunErrorObject">BetaManagedAgentsFileNotFoundRunErrorObject</a>
- <a href="https://pkg.go.dev/github.com/anthropics/anthropic-sdk-go/v2">anthropic</a>.<a href="https://pkg.go.dev/github.com/anthropics/anthropic-sdk-go/v2#BetaManagedAgentsManualTriggerContext">BetaManagedAgentsManualTriggerContext</a>
- <a href="https://pkg.go.dev/github.com/anthropics/anthropic-sdk-go/v2">anthropic</a>.<a href="https://pkg.go.dev/github.com/anthropics/anthropic-sdk-go/v2#BetaManagedAgentsMCPEgressBlockedRunErrorObject">BetaManagedAgentsMCPEgressBlockedRunErrorObject</a>
- <a href="https://pkg.go.dev/github.com/anthropics/anthropic-sdk-go/v2">anthropic</a>.<a href="https://pkg.go.dev/github.com/anthropics/anthropic-sdk-go/v2#BetaManagedAgentsMemoryStoreArchivedRunErrorObject">BetaManagedAgentsMemoryStoreArchivedRunErrorObject</a>
- <a href="https://pkg.go.dev/github.com/anthropics/anthropic-sdk-go/v2">anthropic</a>.<a href="https://pkg.go.dev/github.com/anthropics/anthropic-sdk-go/v2#BetaManagedAgentsOrganizationDisabledRunErrorObject">BetaManagedAgentsOrganizationDisabledRunErrorObject</a>
- <a href="https://pkg.go.dev/github.com/anthropics/anthropic-sdk-go/v2">anthropic</a>.<a href="https://pkg.go.dev/github.com/anthropics/anthropic-sdk-go/v2#BetaManagedAgentsScheduleTriggerContext">BetaManagedAgentsScheduleTriggerContext</a>
- <a href="https://pkg.go.dev/github.com/anthropics/anthropic-sdk-go/v2">anthropic</a>.<a href="https://pkg.go.dev/github.com/anthropics/anthropic-sdk-go/v2#BetaManagedAgentsSelfHostedResourcesUnsupportedRunErrorObject">BetaManagedAgentsSelfHostedResourcesUnsupportedRunErrorObject</a>
- <a href="https://pkg.go.dev/github.com/anthropics/anthropic-sdk-go/v2">anthropic</a>.<a href="https://pkg.go.dev/github.com/anthropics/anthropic-sdk-go/v2#BetaManagedAgentsSessionCreationRejectedRunErrorObject">BetaManagedAgentsSessionCreationRejectedRunErrorObject</a>
- <a href="https://pkg.go.dev/github.com/anthropics/anthropic-sdk-go/v2">anthropic</a>.<a href="https://pkg.go.dev/github.com/anthropics/anthropic-sdk-go/v2#BetaManagedAgentsSessionRateLimitedRunErrorObject">BetaManagedAgentsSessionRateLimitedRunErrorObject</a>
- <a href="https://pkg.go.dev/github.com/anthropics/anthropic-sdk-go/v2">anthropic</a>.<a href="https://pkg.go.dev/github.com/anthropics/anthropic-sdk-go/v2#BetaManagedAgentsSessionResourceNotFoundRunErrorObject">BetaManagedAgentsSessionResourceNotFoundRunErrorObject</a>
- <a href="https://pkg.go.dev/github.com/anthropics/anthropic-sdk-go/v2">anthropic</a>.<a href="https://pkg.go.dev/github.com/anthropics/anthropic-sdk-go/v2#BetaManagedAgentsSkillNotFoundRunErrorObject">BetaManagedAgentsSkillNotFoundRunErrorObject</a>
- <a href="https://pkg.go.dev/github.com/anthropics/anthropic-sdk-go/v2">anthropic</a>.<a href="https://pkg.go.dev/github.com/anthropics/anthropic-sdk-go/v2#BetaManagedAgentsTriggerContextUnion">BetaManagedAgentsTriggerContextUnion</a>
- <a href="https://pkg.go.dev/github.com/anthropics/anthropic-sdk-go/v2">anthropic</a>.<a href="https://pkg.go.dev/github.com/anthropics/anthropic-sdk-go/v2#BetaManagedAgentsUnknownRunErrorObject">BetaManagedAgentsUnknownRunErrorObject</a>
- <a href="https://pkg.go.dev/github.com/anthropics/anthropic-sdk-go/v2">anthropic</a>.<a href="https://pkg.go.dev/github.com/anthropics/anthropic-sdk-go/v2#BetaManagedAgentsVaultArchivedRunErrorObject">BetaManagedAgentsVaultArchivedRunErrorObject</a>
- <a href="https://pkg.go.dev/github.com/anthropics/anthropic-sdk-go/v2">anthropic</a>.<a href="https://pkg.go.dev/github.com/anthropics/anthropic-sdk-go/v2#BetaManagedAgentsVaultNotFoundRunErrorObject">BetaManagedAgentsVaultNotFoundRunErrorObject</a>
- <a href="https://pkg.go.dev/github.com/anthropics/anthropic-sdk-go/v2">anthropic</a>.<a href="https://pkg.go.dev/github.com/anthropics/anthropic-sdk-go/v2#BetaManagedAgentsWorkspaceArchivedRunErrorObject">BetaManagedAgentsWorkspaceArchivedRunErrorObject</a>

Methods:

- <code title="get /v1/deployment_runs/{deployment_run_id}">client.Beta.DeploymentRuns.<a href="https://pkg.go.dev/github.com/anthropics/anthropic-sdk-go/v2#BetaDeploymentRunService.Get">Get</a>(ctx <a href="https://pkg.go.dev/context">context</a>.<a href="https://pkg.go.dev/context#Context">Context</a>, deploymentRunID <a href="https://pkg.go.dev/builtin#string">string</a>, query <a href="https://pkg.go.dev/github.com/anthropics/anthropic-sdk-go/v2">anthropic</a>.<a href="https://pkg.go.dev/github.com/anthropics/anthropic-sdk-go/v2#BetaDeploymentRunGetParams">BetaDeploymentRunGetParams</a>) (\*<a href="https://pkg.go.dev/github.com/anthropics/anthropic-sdk-go/v2">anthropic</a>.<a href="https://pkg.go.dev/github.com/anthropics/anthropic-sdk-go/v2#BetaManagedAgentsDeploymentRun">BetaManagedAgentsDeploymentRun</a>, <a href="https://pkg.go.dev/builtin#error">error</a>)</code>
- <code title="get /v1/deployment_runs">client.Beta.DeploymentRuns.<a href="https://pkg.go.dev/github.com/anthropics/anthropic-sdk-go/v2#BetaDeploymentRunService.List">List</a>(ctx <a href="https://pkg.go.dev/context">context</a>.<a href="https://pkg.go.dev/context#Context">Context</a>, params <a href="https://pkg.go.dev/github.com/anthropics/anthropic-sdk-go/v2">anthropic</a>.<a href="https://pkg.go.dev/github.com/anthropics/anthropic-sdk-go/v2#BetaDeploymentRunListParams">BetaDeploymentRunListParams</a>) (\*<a href="https://pkg.go.dev/github.com/anthropics/anthropic-sdk-go/v2/packages/pagination">pagination</a>.<a href="https://pkg.go.dev/github.com/anthropics/anthropic-sdk-go/v2/packages/pagination#PageCursor">PageCursor</a>[<a href="https://pkg.go.dev/github.com/anthropics/anthropic-sdk-go/v2">anthropic</a>.<a href="https://pkg.go.dev/github.com/anthropics/anthropic-sdk-go/v2#BetaManagedAgentsDeploymentRun">BetaManagedAgentsDeploymentRun</a>], <a href="https://pkg.go.dev/builtin#error">error</a>)</code>

## Vaults

Response Types:

- <a href="https://pkg.go.dev/github.com/anthropics/anthropic-sdk-go/v2">anthropic</a>.<a href="https://pkg.go.dev/github.com/anthropics/anthropic-sdk-go/v2#BetaManagedAgentsDeletedVault">BetaManagedAgentsDeletedVault</a>
- <a href="https://pkg.go.dev/github.com/anthropics/anthropic-sdk-go/v2">anthropic</a>.<a href="https://pkg.go.dev/github.com/anthropics/anthropic-sdk-go/v2#BetaManagedAgentsVault">BetaManagedAgentsVault</a>

Methods:

- <code title="post /v1/vaults">client.Beta.Vaults.<a href="https://pkg.go.dev/github.com/anthropics/anthropic-sdk-go/v2#BetaVaultService.New">New</a>(ctx <a href="https://pkg.go.dev/context">context</a>.<a href="https://pkg.go.dev/context#Context">Context</a>, params <a href="https://pkg.go.dev/github.com/anthropics/anthropic-sdk-go/v2">anthropic</a>.<a href="https://pkg.go.dev/github.com/anthropics/anthropic-sdk-go/v2#BetaVaultNewParams">BetaVaultNewParams</a>) (\*<a href="https://pkg.go.dev/github.com/anthropics/anthropic-sdk-go/v2">anthropic</a>.<a href="https://pkg.go.dev/github.com/anthropics/anthropic-sdk-go/v2#BetaManagedAgentsVault">BetaManagedAgentsVault</a>, <a href="https://pkg.go.dev/builtin#error">error</a>)</code>
- <code title="get /v1/vaults/{vault_id}">client.Beta.Vaults.<a href="https://pkg.go.dev/github.com/anthropics/anthropic-sdk-go/v2#BetaVaultService.Get">Get</a>(ctx <a href="https://pkg.go.dev/context">context</a>.<a href="https://pkg.go.dev/context#Context">Context</a>, vaultID <a href="https://pkg.go.dev/builtin#string">string</a>, query <a href="https://pkg.go.dev/github.com/anthropics/anthropic-sdk-go/v2">anthropic</a>.<a href="https://pkg.go.dev/github.com/anthropics/anthropic-sdk-go/v2#BetaVaultGetParams">BetaVaultGetParams</a>) (\*<a href="https://pkg.go.dev/github.com/anthropics/anthropic-sdk-go/v2">anthropic</a>.<a href="https://pkg.go.dev/github.com/anthropics/anthropic-sdk-go/v2#BetaManagedAgentsVault">BetaManagedAgentsVault</a>, <a href="https://pkg.go.dev/builtin#error">error</a>)</code>
- <code title="post /v1/vaults/{vault_id}">client.Beta.Vaults.<a href="https://pkg.go.dev/github.com/anthropics/anthropic-sdk-go/v2#BetaVaultService.Update">Update</a>(ctx <a href="https://pkg.go.dev/context">context</a>.<a href="https://pkg.go.dev/context#Context">Context</a>, vaultID <a href="https://pkg.go.dev/builtin#string">string</a>, params <a href="https://pkg.go.dev/github.com/anthropics/anthropic-sdk-go/v2">anthropic</a>.<a href="https://pkg.go.dev/github.com/anthropics/anthropic-sdk-go/v2#BetaVaultUpdateParams">BetaVaultUpdateParams</a>) (\*<a href="https://pkg.go.dev/github.com/anthropics/anthropic-sdk-go/v2">anthropic</a>.<a href="https://pkg.go.dev/github.com/anthropics/anthropic-sdk-go/v2#BetaManagedAgentsVault">BetaManagedAgentsVault</a>, <a href="https://pkg.go.dev/builtin#error">error</a>)</code>
- <code title="get /v1/vaults">client.Beta.Vaults.<a href="https://pkg.go.dev/github.com/anthropics/anthropic-sdk-go/v2#BetaVaultService.List">List</a>(ctx <a href="https://pkg.go.dev/context">context</a>.<a href="https://pkg.go.dev/context#Context">Context</a>, params <a href="https://pkg.go.dev/github.com/anthropics/anthropic-sdk-go/v2">anthropic</a>.<a href="https://pkg.go.dev/github.com/anthropics/anthropic-sdk-go/v2#BetaVaultListParams">BetaVaultListParams</a>) (\*<a href="https://pkg.go.dev/github.com/anthropics/anthropic-sdk-go/v2/packages/pagination">pagination</a>.<a href="https://pkg.go.dev/github.com/anthropics/anthropic-sdk-go/v2/packages/pagination#PageCursor">PageCursor</a>[<a href="https://pkg.go.dev/github.com/anthropics/anthropic-sdk-go/v2">anthropic</a>.<a href="https://pkg.go.dev/github.com/anthropics/anthropic-sdk-go/v2#BetaManagedAgentsVault">BetaManagedAgentsVault</a>], <a href="https://pkg.go.dev/builtin#error">error</a>)</code>
- <code title="delete /v1/vaults/{vault_id}">client.Beta.Vaults.<a href="https://pkg.go.dev/github.com/anthropics/anthropic-sdk-go/v2#BetaVaultService.Delete">Delete</a>(ctx <a href="https://pkg.go.dev/context">context</a>.<a href="https://pkg.go.dev/context#Context">Context</a>, vaultID <a href="https://pkg.go.dev/builtin#string">string</a>, body <a href="https://pkg.go.dev/github.com/anthropics/anthropic-sdk-go/v2">anthropic</a>.<a href="https://pkg.go.dev/github.com/anthropics/anthropic-sdk-go/v2#BetaVaultDeleteParams">BetaVaultDeleteParams</a>) (\*<a href="https://pkg.go.dev/github.com/anthropics/anthropic-sdk-go/v2">anthropic</a>.<a href="https://pkg.go.dev/github.com/anthropics/anthropic-sdk-go/v2#BetaManagedAgentsDeletedVault">BetaManagedAgentsDeletedVault</a>, <a href="https://pkg.go.dev/builtin#error">error</a>)</code>
- <code title="post /v1/vaults/{vault_id}/archive">client.Beta.Vaults.<a href="https://pkg.go.dev/github.com/anthropics/anthropic-sdk-go/v2#BetaVaultService.Archive">Archive</a>(ctx <a href="https://pkg.go.dev/context">context</a>.<a href="https://pkg.go.dev/context#Context">Context</a>, vaultID <a href="https://pkg.go.dev/builtin#string">string</a>, body <a href="https://pkg.go.dev/github.com/anthropics/anthropic-sdk-go/v2">anthropic</a>.<a href="https://pkg.go.dev/github.com/anthropics/anthropic-sdk-go/v2#BetaVaultArchiveParams">BetaVaultArchiveParams</a>) (\*<a href="https://pkg.go.dev/github.com/anthropics/anthropic-sdk-go/v2">anthropic</a>.<a href="https://pkg.go.dev/github.com/anthropics/anthropic-sdk-go/v2#BetaManagedAgentsVault">BetaManagedAgentsVault</a>, <a href="https://pkg.go.dev/builtin#error">error</a>)</code>

### Credentials

Params Types:

- <a href="https://pkg.go.dev/github.com/anthropics/anthropic-sdk-go/v2">anthropic</a>.<a href="https://pkg.go.dev/github.com/anthropics/anthropic-sdk-go/v2#BetaManagedAgentsCredentialNetworkingParamsUnion">BetaManagedAgentsCredentialNetworkingParamsUnion</a>
- <a href="https://pkg.go.dev/github.com/anthropics/anthropic-sdk-go/v2">anthropic</a>.<a href="https://pkg.go.dev/github.com/anthropics/anthropic-sdk-go/v2#BetaManagedAgentsEnvironmentVariableCreateParams">BetaManagedAgentsEnvironmentVariableCreateParams</a>
- <a href="https://pkg.go.dev/github.com/anthropics/anthropic-sdk-go/v2">anthropic</a>.<a href="https://pkg.go.dev/github.com/anthropics/anthropic-sdk-go/v2#BetaManagedAgentsEnvironmentVariableUpdateParams">BetaManagedAgentsEnvironmentVariableUpdateParams</a>
- <a href="https://pkg.go.dev/github.com/anthropics/anthropic-sdk-go/v2">anthropic</a>.<a href="https://pkg.go.dev/github.com/anthropics/anthropic-sdk-go/v2#BetaManagedAgentsInjectionLocationParams">BetaManagedAgentsInjectionLocationParams</a>
- <a href="https://pkg.go.dev/github.com/anthropics/anthropic-sdk-go/v2">anthropic</a>.<a href="https://pkg.go.dev/github.com/anthropics/anthropic-sdk-go/v2#BetaManagedAgentsInjectionLocationUpdateParams">BetaManagedAgentsInjectionLocationUpdateParams</a>
- <a href="https://pkg.go.dev/github.com/anthropics/anthropic-sdk-go/v2">anthropic</a>.<a href="https://pkg.go.dev/github.com/anthropics/anthropic-sdk-go/v2#BetaManagedAgentsLimitedCredentialNetworkingParams">BetaManagedAgentsLimitedCredentialNetworkingParams</a>
- <a href="https://pkg.go.dev/github.com/anthropics/anthropic-sdk-go/v2">anthropic</a>.<a href="https://pkg.go.dev/github.com/anthropics/anthropic-sdk-go/v2#BetaManagedAgentsMCPOAuthCreateParams">BetaManagedAgentsMCPOAuthCreateParams</a>
- <a href="https://pkg.go.dev/github.com/anthropics/anthropic-sdk-go/v2">anthropic</a>.<a href="https://pkg.go.dev/github.com/anthropics/anthropic-sdk-go/v2#BetaManagedAgentsMCPOAuthRefreshParams">BetaManagedAgentsMCPOAuthRefreshParams</a>
- <a href="https://pkg.go.dev/github.com/anthropics/anthropic-sdk-go/v2">anthropic</a>.<a href="https://pkg.go.dev/github.com/anthropics/anthropic-sdk-go/v2#BetaManagedAgentsMCPOAuthRefreshUpdateParams">BetaManagedAgentsMCPOAuthRefreshUpdateParams</a>
- <a href="https://pkg.go.dev/github.com/anthropics/anthropic-sdk-go/v2">anthropic</a>.<a href="https://pkg.go.dev/github.com/anthropics/anthropic-sdk-go/v2#BetaManagedAgentsMCPOAuthUpdateParams">BetaManagedAgentsMCPOAuthUpdateParams</a>
- <a href="https://pkg.go.dev/github.com/anthropics/anthropic-sdk-go/v2">anthropic</a>.<a href="https://pkg.go.dev/github.com/anthropics/anthropic-sdk-go/v2#BetaManagedAgentsStaticBearerCreateParams">BetaManagedAgentsStaticBearerCreateParams</a>
- <a href="https://pkg.go.dev/github.com/anthropics/anthropic-sdk-go/v2">anthropic</a>.<a href="https://pkg.go.dev/github.com/anthropics/anthropic-sdk-go/v2#BetaManagedAgentsStaticBearerUpdateParams">BetaManagedAgentsStaticBearerUpdateParams</a>
- <a href="https://pkg.go.dev/github.com/anthropics/anthropic-sdk-go/v2">anthropic</a>.<a href="https://pkg.go.dev/github.com/anthropics/anthropic-sdk-go/v2#BetaManagedAgentsTokenEndpointAuthBasicParam">BetaManagedAgentsTokenEndpointAuthBasicParam</a>
- <a href="https://pkg.go.dev/github.com/anthropics/anthropic-sdk-go/v2">anthropic</a>.<a href="https://pkg.go.dev/github.com/anthropics/anthropic-sdk-go/v2#BetaManagedAgentsTokenEndpointAuthBasicUpdateParam">BetaManagedAgentsTokenEndpointAuthBasicUpdateParam</a>
- <a href="https://pkg.go.dev/github.com/anthropics/anthropic-sdk-go/v2">anthropic</a>.<a href="https://pkg.go.dev/github.com/anthropics/anthropic-sdk-go/v2#BetaManagedAgentsTokenEndpointAuthNoneParam">BetaManagedAgentsTokenEndpointAuthNoneParam</a>
- <a href="https://pkg.go.dev/github.com/anthropics/anthropic-sdk-go/v2">anthropic</a>.<a href="https://pkg.go.dev/github.com/anthropics/anthropic-sdk-go/v2#BetaManagedAgentsTokenEndpointAuthPostParam">BetaManagedAgentsTokenEndpointAuthPostParam</a>
- <a href="https://pkg.go.dev/github.com/anthropics/anthropic-sdk-go/v2">anthropic</a>.<a href="https://pkg.go.dev/github.com/anthropics/anthropic-sdk-go/v2#BetaManagedAgentsTokenEndpointAuthPostUpdateParam">BetaManagedAgentsTokenEndpointAuthPostUpdateParam</a>
- <a href="https://pkg.go.dev/github.com/anthropics/anthropic-sdk-go/v2">anthropic</a>.<a href="https://pkg.go.dev/github.com/anthropics/anthropic-sdk-go/v2#BetaManagedAgentsUnrestrictedCredentialNetworkingParams">BetaManagedAgentsUnrestrictedCredentialNetworkingParams</a>

Response Types:

- <a href="https://pkg.go.dev/github.com/anthropics/anthropic-sdk-go/v2">anthropic</a>.<a href="https://pkg.go.dev/github.com/anthropics/anthropic-sdk-go/v2#BetaManagedAgentsCredential">BetaManagedAgentsCredential</a>
- <a href="https://pkg.go.dev/github.com/anthropics/anthropic-sdk-go/v2">anthropic</a>.<a href="https://pkg.go.dev/github.com/anthropics/anthropic-sdk-go/v2#BetaManagedAgentsCredentialValidation">BetaManagedAgentsCredentialValidation</a>
- <a href="https://pkg.go.dev/github.com/anthropics/anthropic-sdk-go/v2">anthropic</a>.<a href="https://pkg.go.dev/github.com/anthropics/anthropic-sdk-go/v2#BetaManagedAgentsCredentialValidationStatus">BetaManagedAgentsCredentialValidationStatus</a>
- <a href="https://pkg.go.dev/github.com/anthropics/anthropic-sdk-go/v2">anthropic</a>.<a href="https://pkg.go.dev/github.com/anthropics/anthropic-sdk-go/v2#BetaManagedAgentsDeletedCredential">BetaManagedAgentsDeletedCredential</a>
- <a href="https://pkg.go.dev/github.com/anthropics/anthropic-sdk-go/v2">anthropic</a>.<a href="https://pkg.go.dev/github.com/anthropics/anthropic-sdk-go/v2#BetaManagedAgentsEnvironmentVariableAuthResponse">BetaManagedAgentsEnvironmentVariableAuthResponse</a>
- <a href="https://pkg.go.dev/github.com/anthropics/anthropic-sdk-go/v2">anthropic</a>.<a href="https://pkg.go.dev/github.com/anthropics/anthropic-sdk-go/v2#BetaManagedAgentsInjectionLocationResponse">BetaManagedAgentsInjectionLocationResponse</a>
- <a href="https://pkg.go.dev/github.com/anthropics/anthropic-sdk-go/v2">anthropic</a>.<a href="https://pkg.go.dev/github.com/anthropics/anthropic-sdk-go/v2#BetaManagedAgentsLimitedCredentialNetworkingResponse">BetaManagedAgentsLimitedCredentialNetworkingResponse</a>
- <a href="https://pkg.go.dev/github.com/anthropics/anthropic-sdk-go/v2">anthropic</a>.<a href="https://pkg.go.dev/github.com/anthropics/anthropic-sdk-go/v2#BetaManagedAgentsMCPOAuthAuthResponse">BetaManagedAgentsMCPOAuthAuthResponse</a>
- <a href="https://pkg.go.dev/github.com/anthropics/anthropic-sdk-go/v2">anthropic</a>.<a href="https://pkg.go.dev/github.com/anthropics/anthropic-sdk-go/v2#BetaManagedAgentsMCPOAuthRefreshResponse">BetaManagedAgentsMCPOAuthRefreshResponse</a>
- <a href="https://pkg.go.dev/github.com/anthropics/anthropic-sdk-go/v2">anthropic</a>.<a href="https://pkg.go.dev/github.com/anthropics/anthropic-sdk-go/v2#BetaManagedAgentsMCPProbe">BetaManagedAgentsMCPProbe</a>
- <a href="https://pkg.go.dev/github.com/anthropics/anthropic-sdk-go/v2">anthropic</a>.<a href="https://pkg.go.dev/github.com/anthropics/anthropic-sdk-go/v2#BetaManagedAgentsRefreshHTTPResponse">BetaManagedAgentsRefreshHTTPResponse</a>
- <a href="https://pkg.go.dev/github.com/anthropics/anthropic-sdk-go/v2">anthropic</a>.<a href="https://pkg.go.dev/github.com/anthropics/anthropic-sdk-go/v2#BetaManagedAgentsRefreshObject">BetaManagedAgentsRefreshObject</a>
- <a href="https://pkg.go.dev/github.com/anthropics/anthropic-sdk-go/v2">anthropic</a>.<a href="https://pkg.go.dev/github.com/anthropics/anthropic-sdk-go/v2#BetaManagedAgentsStaticBearerAuthResponse">BetaManagedAgentsStaticBearerAuthResponse</a>
- <a href="https://pkg.go.dev/github.com/anthropics/anthropic-sdk-go/v2">anthropic</a>.<a href="https://pkg.go.dev/github.com/anthropics/anthropic-sdk-go/v2#BetaManagedAgentsTokenEndpointAuthBasicResponse">BetaManagedAgentsTokenEndpointAuthBasicResponse</a>
- <a href="https://pkg.go.dev/github.com/anthropics/anthropic-sdk-go/v2">anthropic</a>.<a href="https://pkg.go.dev/github.com/anthropics/anthropic-sdk-go/v2#BetaManagedAgentsTokenEndpointAuthNoneResponse">BetaManagedAgentsTokenEndpointAuthNoneResponse</a>
- <a href="https://pkg.go.dev/github.com/anthropics/anthropic-sdk-go/v2">anthropic</a>.<a href="https://pkg.go.dev/github.com/anthropics/anthropic-sdk-go/v2#BetaManagedAgentsTokenEndpointAuthPostResponse">BetaManagedAgentsTokenEndpointAuthPostResponse</a>
- <a href="https://pkg.go.dev/github.com/anthropics/anthropic-sdk-go/v2">anthropic</a>.<a href="https://pkg.go.dev/github.com/anthropics/anthropic-sdk-go/v2#BetaManagedAgentsUnrestrictedCredentialNetworkingResponse">BetaManagedAgentsUnrestrictedCredentialNetworkingResponse</a>

Methods:

- <code title="post /v1/vaults/{vault_id}/credentials">client.Beta.Vaults.Credentials.<a href="https://pkg.go.dev/github.com/anthropics/anthropic-sdk-go/v2#BetaVaultCredentialService.New">New</a>(ctx <a href="https://pkg.go.dev/context">context</a>.<a href="https://pkg.go.dev/context#Context">Context</a>, vaultID <a href="https://pkg.go.dev/builtin#string">string</a>, params <a href="https://pkg.go.dev/github.com/anthropics/anthropic-sdk-go/v2">anthropic</a>.<a href="https://pkg.go.dev/github.com/anthropics/anthropic-sdk-go/v2#BetaVaultCredentialNewParams">BetaVaultCredentialNewParams</a>) (\*<a href="https://pkg.go.dev/github.com/anthropics/anthropic-sdk-go/v2">anthropic</a>.<a href="https://pkg.go.dev/github.com/anthropics/anthropic-sdk-go/v2#BetaManagedAgentsCredential">BetaManagedAgentsCredential</a>, <a href="https://pkg.go.dev/builtin#error">error</a>)</code>
- <code title="get /v1/vaults/{vault_id}/credentials/{credential_id}">client.Beta.Vaults.Credentials.<a href="https://pkg.go.dev/github.com/anthropics/anthropic-sdk-go/v2#BetaVaultCredentialService.Get">Get</a>(ctx <a href="https://pkg.go.dev/context">context</a>.<a href="https://pkg.go.dev/context#Context">Context</a>, credentialID <a href="https://pkg.go.dev/builtin#string">string</a>, params <a href="https://pkg.go.dev/github.com/anthropics/anthropic-sdk-go/v2">anthropic</a>.<a href="https://pkg.go.dev/github.com/anthropics/anthropic-sdk-go/v2#BetaVaultCredentialGetParams">BetaVaultCredentialGetParams</a>) (\*<a href="https://pkg.go.dev/github.com/anthropics/anthropic-sdk-go/v2">anthropic</a>.<a href="https://pkg.go.dev/github.com/anthropics/anthropic-sdk-go/v2#BetaManagedAgentsCredential">BetaManagedAgentsCredential</a>, <a href="https://pkg.go.dev/builtin#error">error</a>)</code>
- <code title="post /v1/vaults/{vault_id}/credentials/{credential_id}">client.Beta.Vaults.Credentials.<a href="https://pkg.go.dev/github.com/anthropics/anthropic-sdk-go/v2#BetaVaultCredentialService.Update">Update</a>(ctx <a href="https://pkg.go.dev/context">context</a>.<a href="https://pkg.go.dev/context#Context">Context</a>, credentialID <a href="https://pkg.go.dev/builtin#string">string</a>, params <a href="https://pkg.go.dev/github.com/anthropics/anthropic-sdk-go/v2">anthropic</a>.<a href="https://pkg.go.dev/github.com/anthropics/anthropic-sdk-go/v2#BetaVaultCredentialUpdateParams">BetaVaultCredentialUpdateParams</a>) (\*<a href="https://pkg.go.dev/github.com/anthropics/anthropic-sdk-go/v2">anthropic</a>.<a href="https://pkg.go.dev/github.com/anthropics/anthropic-sdk-go/v2#BetaManagedAgentsCredential">BetaManagedAgentsCredential</a>, <a href="https://pkg.go.dev/builtin#error">error</a>)</code>
- <code title="get /v1/vaults/{vault_id}/credentials">client.Beta.Vaults.Credentials.<a href="https://pkg.go.dev/github.com/anthropics/anthropic-sdk-go/v2#BetaVaultCredentialService.List">List</a>(ctx <a href="https://pkg.go.dev/context">context</a>.<a href="https://pkg.go.dev/context#Context">Context</a>, vaultID <a href="https://pkg.go.dev/builtin#string">string</a>, params <a href="https://pkg.go.dev/github.com/anthropics/anthropic-sdk-go/v2">anthropic</a>.<a href="https://pkg.go.dev/github.com/anthropics/anthropic-sdk-go/v2#BetaVaultCredentialListParams">BetaVaultCredentialListParams</a>) (\*<a href="https://pkg.go.dev/github.com/anthropics/anthropic-sdk-go/v2/packages/pagination">pagination</a>.<a href="https://pkg.go.dev/github.com/anthropics/anthropic-sdk-go/v2/packages/pagination#PageCursor">PageCursor</a>[<a href="https://pkg.go.dev/github.com/anthropics/anthropic-sdk-go/v2">anthropic</a>.<a href="https://pkg.go.dev/github.com/anthropics/anthropic-sdk-go/v2#BetaManagedAgentsCredential">BetaManagedAgentsCredential</a>], <a href="https://pkg.go.dev/builtin#error">error</a>)</code>
- <code title="delete /v1/vaults/{vault_id}/credentials/{credential_id}">client.Beta.Vaults.Credentials.<a href="https://pkg.go.dev/github.com/anthropics/anthropic-sdk-go/v2#BetaVaultCredentialService.Delete">Delete</a>(ctx <a href="https://pkg.go.dev/context">context</a>.<a href="https://pkg.go.dev/context#Context">Context</a>, credentialID <a href="https://pkg.go.dev/builtin#string">string</a>, params <a href="https://pkg.go.dev/github.com/anthropics/anthropic-sdk-go/v2">anthropic</a>.<a href="https://pkg.go.dev/github.com/anthropics/anthropic-sdk-go/v2#BetaVaultCredentialDeleteParams">BetaVaultCredentialDeleteParams</a>) (\*<a href="https://pkg.go.dev/github.com/anthropics/anthropic-sdk-go/v2">anthropic</a>.<a href="https://pkg.go.dev/github.com/anthropics/anthropic-sdk-go/v2#BetaManagedAgentsDeletedCredential">BetaManagedAgentsDeletedCredential</a>, <a href="https://pkg.go.dev/builtin#error">error</a>)</code>
- <code title="post /v1/vaults/{vault_id}/credentials/{credential_id}/archive">client.Beta.Vaults.Credentials.<a href="https://pkg.go.dev/github.com/anthropics/anthropic-sdk-go/v2#BetaVaultCredentialService.Archive">Archive</a>(ctx <a href="https://pkg.go.dev/context">context</a>.<a href="https://pkg.go.dev/context#Context">Context</a>, credentialID <a href="https://pkg.go.dev/builtin#string">string</a>, params <a href="https://pkg.go.dev/github.com/anthropics/anthropic-sdk-go/v2">anthropic</a>.<a href="https://pkg.go.dev/github.com/anthropics/anthropic-sdk-go/v2#BetaVaultCredentialArchiveParams">BetaVaultCredentialArchiveParams</a>) (\*<a href="https://pkg.go.dev/github.com/anthropics/anthropic-sdk-go/v2">anthropic</a>.<a href="https://pkg.go.dev/github.com/anthropics/anthropic-sdk-go/v2#BetaManagedAgentsCredential">BetaManagedAgentsCredential</a>, <a href="https://pkg.go.dev/builtin#error">error</a>)</code>
- <code title="post /v1/vaults/{vault_id}/credentials/{credential_id}/mcp_oauth_validate">client.Beta.Vaults.Credentials.<a href="https://pkg.go.dev/github.com/anthropics/anthropic-sdk-go/v2#BetaVaultCredentialService.MCPOAuthValidate">MCPOAuthValidate</a>(ctx <a href="https://pkg.go.dev/context">context</a>.<a href="https://pkg.go.dev/context#Context">Context</a>, credentialID <a href="https://pkg.go.dev/builtin#string">string</a>, params <a href="https://pkg.go.dev/github.com/anthropics/anthropic-sdk-go/v2">anthropic</a>.<a href="https://pkg.go.dev/github.com/anthropics/anthropic-sdk-go/v2#BetaVaultCredentialMCPOAuthValidateParams">BetaVaultCredentialMCPOAuthValidateParams</a>) (\*<a href="https://pkg.go.dev/github.com/anthropics/anthropic-sdk-go/v2">anthropic</a>.<a href="https://pkg.go.dev/github.com/anthropics/anthropic-sdk-go/v2#BetaManagedAgentsCredentialValidation">BetaManagedAgentsCredentialValidation</a>, <a href="https://pkg.go.dev/builtin#error">error</a>)</code>

## MemoryStores

Response Types:

- <a href="https://pkg.go.dev/github.com/anthropics/anthropic-sdk-go/v2">anthropic</a>.<a href="https://pkg.go.dev/github.com/anthropics/anthropic-sdk-go/v2#BetaManagedAgentsDeletedMemoryStore">BetaManagedAgentsDeletedMemoryStore</a>
- <a href="https://pkg.go.dev/github.com/anthropics/anthropic-sdk-go/v2">anthropic</a>.<a href="https://pkg.go.dev/github.com/anthropics/anthropic-sdk-go/v2#BetaManagedAgentsMemoryStore">BetaManagedAgentsMemoryStore</a>

Methods:

- <code title="post /v1/memory_stores">client.Beta.MemoryStores.<a href="https://pkg.go.dev/github.com/anthropics/anthropic-sdk-go/v2#BetaMemoryStoreService.New">New</a>(ctx <a href="https://pkg.go.dev/context">context</a>.<a href="https://pkg.go.dev/context#Context">Context</a>, params <a href="https://pkg.go.dev/github.com/anthropics/anthropic-sdk-go/v2">anthropic</a>.<a href="https://pkg.go.dev/github.com/anthropics/anthropic-sdk-go/v2#BetaMemoryStoreNewParams">BetaMemoryStoreNewParams</a>) (\*<a href="https://pkg.go.dev/github.com/anthropics/anthropic-sdk-go/v2">anthropic</a>.<a href="https://pkg.go.dev/github.com/anthropics/anthropic-sdk-go/v2#BetaManagedAgentsMemoryStore">BetaManagedAgentsMemoryStore</a>, <a href="https://pkg.go.dev/builtin#error">error</a>)</code>
- <code title="get /v1/memory_stores/{memory_store_id}">client.Beta.MemoryStores.<a href="https://pkg.go.dev/github.com/anthropics/anthropic-sdk-go/v2#BetaMemoryStoreService.Get">Get</a>(ctx <a href="https://pkg.go.dev/context">context</a>.<a href="https://pkg.go.dev/context#Context">Context</a>, memoryStoreID <a href="https://pkg.go.dev/builtin#string">string</a>, query <a href="https://pkg.go.dev/github.com/anthropics/anthropic-sdk-go/v2">anthropic</a>.<a href="https://pkg.go.dev/github.com/anthropics/anthropic-sdk-go/v2#BetaMemoryStoreGetParams">BetaMemoryStoreGetParams</a>) (\*<a href="https://pkg.go.dev/github.com/anthropics/anthropic-sdk-go/v2">anthropic</a>.<a href="https://pkg.go.dev/github.com/anthropics/anthropic-sdk-go/v2#BetaManagedAgentsMemoryStore">BetaManagedAgentsMemoryStore</a>, <a href="https://pkg.go.dev/builtin#error">error</a>)</code>
- <code title="post /v1/memory_stores/{memory_store_id}">client.Beta.MemoryStores.<a href="https://pkg.go.dev/github.com/anthropics/anthropic-sdk-go/v2#BetaMemoryStoreService.Update">Update</a>(ctx <a href="https://pkg.go.dev/context">context</a>.<a href="https://pkg.go.dev/context#Context">Context</a>, memoryStoreID <a href="https://pkg.go.dev/builtin#string">string</a>, params <a href="https://pkg.go.dev/github.com/anthropics/anthropic-sdk-go/v2">anthropic</a>.<a href="https://pkg.go.dev/github.com/anthropics/anthropic-sdk-go/v2#BetaMemoryStoreUpdateParams">BetaMemoryStoreUpdateParams</a>) (\*<a href="https://pkg.go.dev/github.com/anthropics/anthropic-sdk-go/v2">anthropic</a>.<a href="https://pkg.go.dev/github.com/anthropics/anthropic-sdk-go/v2#BetaManagedAgentsMemoryStore">BetaManagedAgentsMemoryStore</a>, <a href="https://pkg.go.dev/builtin#error">error</a>)</code>
- <code title="get /v1/memory_stores">client.Beta.MemoryStores.<a href="https://pkg.go.dev/github.com/anthropics/anthropic-sdk-go/v2#BetaMemoryStoreService.List">List</a>(ctx <a href="https://pkg.go.dev/context">context</a>.<a href="https://pkg.go.dev/context#Context">Context</a>, params <a href="https://pkg.go.dev/github.com/anthropics/anthropic-sdk-go/v2">anthropic</a>.<a href="https://pkg.go.dev/github.com/anthropics/anthropic-sdk-go/v2#BetaMemoryStoreListParams">BetaMemoryStoreListParams</a>) (\*<a href="https://pkg.go.dev/github.com/anthropics/anthropic-sdk-go/v2/packages/pagination">pagination</a>.<a href="https://pkg.go.dev/github.com/anthropics/anthropic-sdk-go/v2/packages/pagination#PageCursor">PageCursor</a>[<a href="https://pkg.go.dev/github.com/anthropics/anthropic-sdk-go/v2">anthropic</a>.<a href="https://pkg.go.dev/github.com/anthropics/anthropic-sdk-go/v2#BetaManagedAgentsMemoryStore">BetaManagedAgentsMemoryStore</a>], <a href="https://pkg.go.dev/builtin#error">error</a>)</code>
- <code title="delete /v1/memory_stores/{memory_store_id}">client.Beta.MemoryStores.<a href="https://pkg.go.dev/github.com/anthropics/anthropic-sdk-go/v2#BetaMemoryStoreService.Delete">Delete</a>(ctx <a href="https://pkg.go.dev/context">context</a>.<a href="https://pkg.go.dev/context#Context">Context</a>, memoryStoreID <a href="https://pkg.go.dev/builtin#string">string</a>, body <a href="https://pkg.go.dev/github.com/anthropics/anthropic-sdk-go/v2">anthropic</a>.<a href="https://pkg.go.dev/github.com/anthropics/anthropic-sdk-go/v2#BetaMemoryStoreDeleteParams">BetaMemoryStoreDeleteParams</a>) (\*<a href="https://pkg.go.dev/github.com/anthropics/anthropic-sdk-go/v2">anthropic</a>.<a href="https://pkg.go.dev/github.com/anthropics/anthropic-sdk-go/v2#BetaManagedAgentsDeletedMemoryStore">BetaManagedAgentsDeletedMemoryStore</a>, <a href="https://pkg.go.dev/builtin#error">error</a>)</code>
- <code title="post /v1/memory_stores/{memory_store_id}/archive">client.Beta.MemoryStores.<a href="https://pkg.go.dev/github.com/anthropics/anthropic-sdk-go/v2#BetaMemoryStoreService.Archive">Archive</a>(ctx <a href="https://pkg.go.dev/context">context</a>.<a href="https://pkg.go.dev/context#Context">Context</a>, memoryStoreID <a href="https://pkg.go.dev/builtin#string">string</a>, body <a href="https://pkg.go.dev/github.com/anthropics/anthropic-sdk-go/v2">anthropic</a>.<a href="https://pkg.go.dev/github.com/anthropics/anthropic-sdk-go/v2#BetaMemoryStoreArchiveParams">BetaMemoryStoreArchiveParams</a>) (\*<a href="https://pkg.go.dev/github.com/anthropics/anthropic-sdk-go/v2">anthropic</a>.<a href="https://pkg.go.dev/github.com/anthropics/anthropic-sdk-go/v2#BetaManagedAgentsMemoryStore">BetaManagedAgentsMemoryStore</a>, <a href="https://pkg.go.dev/builtin#error">error</a>)</code>

### Memories

Params Types:

- <a href="https://pkg.go.dev/github.com/anthropics/anthropic-sdk-go/v2">anthropic</a>.<a href="https://pkg.go.dev/github.com/anthropics/anthropic-sdk-go/v2#BetaManagedAgentsMemoryView">BetaManagedAgentsMemoryView</a>
- <a href="https://pkg.go.dev/github.com/anthropics/anthropic-sdk-go/v2">anthropic</a>.<a href="https://pkg.go.dev/github.com/anthropics/anthropic-sdk-go/v2#BetaManagedAgentsPreconditionParam">BetaManagedAgentsPreconditionParam</a>

Response Types:

- <a href="https://pkg.go.dev/github.com/anthropics/anthropic-sdk-go/v2">anthropic</a>.<a href="https://pkg.go.dev/github.com/anthropics/anthropic-sdk-go/v2#BetaManagedAgentsDeletedMemory">BetaManagedAgentsDeletedMemory</a>
- <a href="https://pkg.go.dev/github.com/anthropics/anthropic-sdk-go/v2">anthropic</a>.<a href="https://pkg.go.dev/github.com/anthropics/anthropic-sdk-go/v2#BetaManagedAgentsMemory">BetaManagedAgentsMemory</a>
- <a href="https://pkg.go.dev/github.com/anthropics/anthropic-sdk-go/v2">anthropic</a>.<a href="https://pkg.go.dev/github.com/anthropics/anthropic-sdk-go/v2#BetaManagedAgentsMemoryListItemUnion">BetaManagedAgentsMemoryListItemUnion</a>
- <a href="https://pkg.go.dev/github.com/anthropics/anthropic-sdk-go/v2">anthropic</a>.<a href="https://pkg.go.dev/github.com/anthropics/anthropic-sdk-go/v2#BetaManagedAgentsMemoryPrefix">BetaManagedAgentsMemoryPrefix</a>

Methods:

- <code title="post /v1/memory_stores/{memory_store_id}/memories">client.Beta.MemoryStores.Memories.<a href="https://pkg.go.dev/github.com/anthropics/anthropic-sdk-go/v2#BetaMemoryStoreMemoryService.New">New</a>(ctx <a href="https://pkg.go.dev/context">context</a>.<a href="https://pkg.go.dev/context#Context">Context</a>, memoryStoreID <a href="https://pkg.go.dev/builtin#string">string</a>, params <a href="https://pkg.go.dev/github.com/anthropics/anthropic-sdk-go/v2">anthropic</a>.<a href="https://pkg.go.dev/github.com/anthropics/anthropic-sdk-go/v2#BetaMemoryStoreMemoryNewParams">BetaMemoryStoreMemoryNewParams</a>) (\*<a href="https://pkg.go.dev/github.com/anthropics/anthropic-sdk-go/v2">anthropic</a>.<a href="https://pkg.go.dev/github.com/anthropics/anthropic-sdk-go/v2#BetaManagedAgentsMemory">BetaManagedAgentsMemory</a>, <a href="https://pkg.go.dev/builtin#error">error</a>)</code>
- <code title="get /v1/memory_stores/{memory_store_id}/memories/{memory_id}">client.Beta.MemoryStores.Memories.<a href="https://pkg.go.dev/github.com/anthropics/anthropic-sdk-go/v2#BetaMemoryStoreMemoryService.Get">Get</a>(ctx <a href="https://pkg.go.dev/context">context</a>.<a href="https://pkg.go.dev/context#Context">Context</a>, memoryID <a href="https://pkg.go.dev/builtin#string">string</a>, params <a href="https://pkg.go.dev/github.com/anthropics/anthropic-sdk-go/v2">anthropic</a>.<a href="https://pkg.go.dev/github.com/anthropics/anthropic-sdk-go/v2#BetaMemoryStoreMemoryGetParams">BetaMemoryStoreMemoryGetParams</a>) (\*<a href="https://pkg.go.dev/github.com/anthropics/anthropic-sdk-go/v2">anthropic</a>.<a href="https://pkg.go.dev/github.com/anthropics/anthropic-sdk-go/v2#BetaManagedAgentsMemory">BetaManagedAgentsMemory</a>, <a href="https://pkg.go.dev/builtin#error">error</a>)</code>
- <code title="post /v1/memory_stores/{memory_store_id}/memories/{memory_id}">client.Beta.MemoryStores.Memories.<a href="https://pkg.go.dev/github.com/anthropics/anthropic-sdk-go/v2#BetaMemoryStoreMemoryService.Update">Update</a>(ctx <a href="https://pkg.go.dev/context">context</a>.<a href="https://pkg.go.dev/context#Context">Context</a>, memoryID <a href="https://pkg.go.dev/builtin#string">string</a>, params <a href="https://pkg.go.dev/github.com/anthropics/anthropic-sdk-go/v2">anthropic</a>.<a href="https://pkg.go.dev/github.com/anthropics/anthropic-sdk-go/v2#BetaMemoryStoreMemoryUpdateParams">BetaMemoryStoreMemoryUpdateParams</a>) (\*<a href="https://pkg.go.dev/github.com/anthropics/anthropic-sdk-go/v2">anthropic</a>.<a href="https://pkg.go.dev/github.com/anthropics/anthropic-sdk-go/v2#BetaManagedAgentsMemory">BetaManagedAgentsMemory</a>, <a href="https://pkg.go.dev/builtin#error">error</a>)</code>
- <code title="get /v1/memory_stores/{memory_store_id}/memories">client.Beta.MemoryStores.Memories.<a href="https://pkg.go.dev/github.com/anthropics/anthropic-sdk-go/v2#BetaMemoryStoreMemoryService.List">List</a>(ctx <a href="https://pkg.go.dev/context">context</a>.<a href="https://pkg.go.dev/context#Context">Context</a>, memoryStoreID <a href="https://pkg.go.dev/builtin#string">string</a>, params <a href="https://pkg.go.dev/github.com/anthropics/anthropic-sdk-go/v2">anthropic</a>.<a href="https://pkg.go.dev/github.com/anthropics/anthropic-sdk-go/v2#BetaMemoryStoreMemoryListParams">BetaMemoryStoreMemoryListParams</a>) (\*<a href="https://pkg.go.dev/github.com/anthropics/anthropic-sdk-go/v2/packages/pagination">pagination</a>.<a href="https://pkg.go.dev/github.com/anthropics/anthropic-sdk-go/v2/packages/pagination#PageCursor">PageCursor</a>[<a href="https://pkg.go.dev/github.com/anthropics/anthropic-sdk-go/v2">anthropic</a>.<a href="https://pkg.go.dev/github.com/anthropics/anthropic-sdk-go/v2#BetaManagedAgentsMemoryListItemUnion">BetaManagedAgentsMemoryListItemUnion</a>], <a href="https://pkg.go.dev/builtin#error">error</a>)</code>
- <code title="delete /v1/memory_stores/{memory_store_id}/memories/{memory_id}">client.Beta.MemoryStores.Memories.<a href="https://pkg.go.dev/github.com/anthropics/anthropic-sdk-go/v2#BetaMemoryStoreMemoryService.Delete">Delete</a>(ctx <a href="https://pkg.go.dev/context">context</a>.<a href="https://pkg.go.dev/context#Context">Context</a>, memoryID <a href="https://pkg.go.dev/builtin#string">string</a>, params <a href="https://pkg.go.dev/github.com/anthropics/anthropic-sdk-go/v2">anthropic</a>.<a href="https://pkg.go.dev/github.com/anthropics/anthropic-sdk-go/v2#BetaMemoryStoreMemoryDeleteParams">BetaMemoryStoreMemoryDeleteParams</a>) (\*<a href="https://pkg.go.dev/github.com/anthropics/anthropic-sdk-go/v2">anthropic</a>.<a href="https://pkg.go.dev/github.com/anthropics/anthropic-sdk-go/v2#BetaManagedAgentsDeletedMemory">BetaManagedAgentsDeletedMemory</a>, <a href="https://pkg.go.dev/builtin#error">error</a>)</code>

### MemoryVersions

Params Types:

- <a href="https://pkg.go.dev/github.com/anthropics/anthropic-sdk-go/v2">anthropic</a>.<a href="https://pkg.go.dev/github.com/anthropics/anthropic-sdk-go/v2#BetaManagedAgentsMemoryVersionOperation">BetaManagedAgentsMemoryVersionOperation</a>

Response Types:

- <a href="https://pkg.go.dev/github.com/anthropics/anthropic-sdk-go/v2">anthropic</a>.<a href="https://pkg.go.dev/github.com/anthropics/anthropic-sdk-go/v2#BetaManagedAgentsActorUnion">BetaManagedAgentsActorUnion</a>
- <a href="https://pkg.go.dev/github.com/anthropics/anthropic-sdk-go/v2">anthropic</a>.<a href="https://pkg.go.dev/github.com/anthropics/anthropic-sdk-go/v2#BetaManagedAgentsAPIActor">BetaManagedAgentsAPIActor</a>
- <a href="https://pkg.go.dev/github.com/anthropics/anthropic-sdk-go/v2">anthropic</a>.<a href="https://pkg.go.dev/github.com/anthropics/anthropic-sdk-go/v2#BetaManagedAgentsMemoryVersion">BetaManagedAgentsMemoryVersion</a>
- <a href="https://pkg.go.dev/github.com/anthropics/anthropic-sdk-go/v2">anthropic</a>.<a href="https://pkg.go.dev/github.com/anthropics/anthropic-sdk-go/v2#BetaManagedAgentsMemoryVersionOperation">BetaManagedAgentsMemoryVersionOperation</a>
- <a href="https://pkg.go.dev/github.com/anthropics/anthropic-sdk-go/v2">anthropic</a>.<a href="https://pkg.go.dev/github.com/anthropics/anthropic-sdk-go/v2#BetaManagedAgentsServiceAccountActor">BetaManagedAgentsServiceAccountActor</a>
- <a href="https://pkg.go.dev/github.com/anthropics/anthropic-sdk-go/v2">anthropic</a>.<a href="https://pkg.go.dev/github.com/anthropics/anthropic-sdk-go/v2#BetaManagedAgentsSessionActor">BetaManagedAgentsSessionActor</a>
- <a href="https://pkg.go.dev/github.com/anthropics/anthropic-sdk-go/v2">anthropic</a>.<a href="https://pkg.go.dev/github.com/anthropics/anthropic-sdk-go/v2#BetaManagedAgentsUserActor">BetaManagedAgentsUserActor</a>

Methods:

- <code title="get /v1/memory_stores/{memory_store_id}/memory_versions/{memory_version_id}">client.Beta.MemoryStores.MemoryVersions.<a href="https://pkg.go.dev/github.com/anthropics/anthropic-sdk-go/v2#BetaMemoryStoreMemoryVersionService.Get">Get</a>(ctx <a href="https://pkg.go.dev/context">context</a>.<a href="https://pkg.go.dev/context#Context">Context</a>, memoryVersionID <a href="https://pkg.go.dev/builtin#string">string</a>, params <a href="https://pkg.go.dev/github.com/anthropics/anthropic-sdk-go/v2">anthropic</a>.<a href="https://pkg.go.dev/github.com/anthropics/anthropic-sdk-go/v2#BetaMemoryStoreMemoryVersionGetParams">BetaMemoryStoreMemoryVersionGetParams</a>) (\*<a href="https://pkg.go.dev/github.com/anthropics/anthropic-sdk-go/v2">anthropic</a>.<a href="https://pkg.go.dev/github.com/anthropics/anthropic-sdk-go/v2#BetaManagedAgentsMemoryVersion">BetaManagedAgentsMemoryVersion</a>, <a href="https://pkg.go.dev/builtin#error">error</a>)</code>
- <code title="get /v1/memory_stores/{memory_store_id}/memory_versions">client.Beta.MemoryStores.MemoryVersions.<a href="https://pkg.go.dev/github.com/anthropics/anthropic-sdk-go/v2#BetaMemoryStoreMemoryVersionService.List">List</a>(ctx <a href="https://pkg.go.dev/context">context</a>.<a href="https://pkg.go.dev/context#Context">Context</a>, memoryStoreID <a href="https://pkg.go.dev/builtin#string">string</a>, params <a href="https://pkg.go.dev/github.com/anthropics/anthropic-sdk-go/v2">anthropic</a>.<a href="https://pkg.go.dev/github.com/anthropics/anthropic-sdk-go/v2#BetaMemoryStoreMemoryVersionListParams">BetaMemoryStoreMemoryVersionListParams</a>) (\*<a href="https://pkg.go.dev/github.com/anthropics/anthropic-sdk-go/v2/packages/pagination">pagination</a>.<a href="https://pkg.go.dev/github.com/anthropics/anthropic-sdk-go/v2/packages/pagination#PageCursor">PageCursor</a>[<a href="https://pkg.go.dev/github.com/anthropics/anthropic-sdk-go/v2">anthropic</a>.<a href="https://pkg.go.dev/github.com/anthropics/anthropic-sdk-go/v2#BetaManagedAgentsMemoryVersion">BetaManagedAgentsMemoryVersion</a>], <a href="https://pkg.go.dev/builtin#error">error</a>)</code>
- <code title="post /v1/memory_stores/{memory_store_id}/memory_versions/{memory_version_id}/redact">client.Beta.MemoryStores.MemoryVersions.<a href="https://pkg.go.dev/github.com/anthropics/anthropic-sdk-go/v2#BetaMemoryStoreMemoryVersionService.Redact">Redact</a>(ctx <a href="https://pkg.go.dev/context">context</a>.<a href="https://pkg.go.dev/context#Context">Context</a>, memoryVersionID <a href="https://pkg.go.dev/builtin#string">string</a>, params <a href="https://pkg.go.dev/github.com/anthropics/anthropic-sdk-go/v2">anthropic</a>.<a href="https://pkg.go.dev/github.com/anthropics/anthropic-sdk-go/v2#BetaMemoryStoreMemoryVersionRedactParams">BetaMemoryStoreMemoryVersionRedactParams</a>) (\*<a href="https://pkg.go.dev/github.com/anthropics/anthropic-sdk-go/v2">anthropic</a>.<a href="https://pkg.go.dev/github.com/anthropics/anthropic-sdk-go/v2#BetaManagedAgentsMemoryVersion">BetaManagedAgentsMemoryVersion</a>, <a href="https://pkg.go.dev/builtin#error">error</a>)</code>

## Files

Response Types:

- <a href="https://pkg.go.dev/github.com/anthropics/anthropic-sdk-go/v2">anthropic</a>.<a href="https://pkg.go.dev/github.com/anthropics/anthropic-sdk-go/v2#BetaDeletedFile">BetaDeletedFile</a>
- <a href="https://pkg.go.dev/github.com/anthropics/anthropic-sdk-go/v2">anthropic</a>.<a href="https://pkg.go.dev/github.com/anthropics/anthropic-sdk-go/v2#BetaFileMetadata">BetaFileMetadata</a>
- <a href="https://pkg.go.dev/github.com/anthropics/anthropic-sdk-go/v2">anthropic</a>.<a href="https://pkg.go.dev/github.com/anthropics/anthropic-sdk-go/v2#BetaFileScope">BetaFileScope</a>

Methods:

- <code title="get /v1/files">client.Beta.Files.<a href="https://pkg.go.dev/github.com/anthropics/anthropic-sdk-go/v2#BetaFileService.List">List</a>(ctx <a href="https://pkg.go.dev/context">context</a>.<a href="https://pkg.go.dev/context#Context">Context</a>, params <a href="https://pkg.go.dev/github.com/anthropics/anthropic-sdk-go/v2">anthropic</a>.<a href="https://pkg.go.dev/github.com/anthropics/anthropic-sdk-go/v2#BetaFileListParams">BetaFileListParams</a>) (\*<a href="https://pkg.go.dev/github.com/anthropics/anthropic-sdk-go/v2/packages/pagination">pagination</a>.<a href="https://pkg.go.dev/github.com/anthropics/anthropic-sdk-go/v2/packages/pagination#PageCursor">PageCursor</a>[<a href="https://pkg.go.dev/github.com/anthropics/anthropic-sdk-go/v2">anthropic</a>.<a href="https://pkg.go.dev/github.com/anthropics/anthropic-sdk-go/v2#BetaFileMetadata">BetaFileMetadata</a>], <a href="https://pkg.go.dev/builtin#error">error</a>)</code>
- <code title="delete /v1/files/{file_id}">client.Beta.Files.<a href="https://pkg.go.dev/github.com/anthropics/anthropic-sdk-go/v2#BetaFileService.Delete">Delete</a>(ctx <a href="https://pkg.go.dev/context">context</a>.<a href="https://pkg.go.dev/context#Context">Context</a>, fileID <a href="https://pkg.go.dev/builtin#string">string</a>, body <a href="https://pkg.go.dev/github.com/anthropics/anthropic-sdk-go/v2">anthropic</a>.<a href="https://pkg.go.dev/github.com/anthropics/anthropic-sdk-go/v2#BetaFileDeleteParams">BetaFileDeleteParams</a>) (\*<a href="https://pkg.go.dev/github.com/anthropics/anthropic-sdk-go/v2">anthropic</a>.<a href="https://pkg.go.dev/github.com/anthropics/anthropic-sdk-go/v2#BetaDeletedFile">BetaDeletedFile</a>, <a href="https://pkg.go.dev/builtin#error">error</a>)</code>
- <code title="get /v1/files/{file_id}/content">client.Beta.Files.<a href="https://pkg.go.dev/github.com/anthropics/anthropic-sdk-go/v2#BetaFileService.Download">Download</a>(ctx <a href="https://pkg.go.dev/context">context</a>.<a href="https://pkg.go.dev/context#Context">Context</a>, fileID <a href="https://pkg.go.dev/builtin#string">string</a>, query <a href="https://pkg.go.dev/github.com/anthropics/anthropic-sdk-go/v2">anthropic</a>.<a href="https://pkg.go.dev/github.com/anthropics/anthropic-sdk-go/v2#BetaFileDownloadParams">BetaFileDownloadParams</a>) (\*http.Response, <a href="https://pkg.go.dev/builtin#error">error</a>)</code>
- <code title="get /v1/files/{file_id}">client.Beta.Files.<a href="https://pkg.go.dev/github.com/anthropics/anthropic-sdk-go/v2#BetaFileService.GetMetadata">GetMetadata</a>(ctx <a href="https://pkg.go.dev/context">context</a>.<a href="https://pkg.go.dev/context#Context">Context</a>, fileID <a href="https://pkg.go.dev/builtin#string">string</a>, query <a href="https://pkg.go.dev/github.com/anthropics/anthropic-sdk-go/v2">anthropic</a>.<a href="https://pkg.go.dev/github.com/anthropics/anthropic-sdk-go/v2#BetaFileGetMetadataParams">BetaFileGetMetadataParams</a>) (\*<a href="https://pkg.go.dev/github.com/anthropics/anthropic-sdk-go/v2">anthropic</a>.<a href="https://pkg.go.dev/github.com/anthropics/anthropic-sdk-go/v2#BetaFileMetadata">BetaFileMetadata</a>, <a href="https://pkg.go.dev/builtin#error">error</a>)</code>
- <code title="post /v1/files">client.Beta.Files.<a href="https://pkg.go.dev/github.com/anthropics/anthropic-sdk-go/v2#BetaFileService.Upload">Upload</a>(ctx <a href="https://pkg.go.dev/context">context</a>.<a href="https://pkg.go.dev/context#Context">Context</a>, params <a href="https://pkg.go.dev/github.com/anthropics/anthropic-sdk-go/v2">anthropic</a>.<a href="https://pkg.go.dev/github.com/anthropics/anthropic-sdk-go/v2#BetaFileUploadParams">BetaFileUploadParams</a>) (\*<a href="https://pkg.go.dev/github.com/anthropics/anthropic-sdk-go/v2">anthropic</a>.<a href="https://pkg.go.dev/github.com/anthropics/anthropic-sdk-go/v2#BetaFileMetadata">BetaFileMetadata</a>, <a href="https://pkg.go.dev/builtin#error">error</a>)</code>

## Skills

Response Types:

- <a href="https://pkg.go.dev/github.com/anthropics/anthropic-sdk-go/v2">anthropic</a>.<a href="https://pkg.go.dev/github.com/anthropics/anthropic-sdk-go/v2#BetaDeletedSkill">BetaDeletedSkill</a>
- <a href="https://pkg.go.dev/github.com/anthropics/anthropic-sdk-go/v2">anthropic</a>.<a href="https://pkg.go.dev/github.com/anthropics/anthropic-sdk-go/v2#BetaSkill">BetaSkill</a>
- <a href="https://pkg.go.dev/github.com/anthropics/anthropic-sdk-go/v2">anthropic</a>.<a href="https://pkg.go.dev/github.com/anthropics/anthropic-sdk-go/v2#BetaSkillSource">BetaSkillSource</a>

Methods:

- <code title="post /v1/skills">client.Beta.Skills.<a href="https://pkg.go.dev/github.com/anthropics/anthropic-sdk-go/v2#BetaSkillService.New">New</a>(ctx <a href="https://pkg.go.dev/context">context</a>.<a href="https://pkg.go.dev/context#Context">Context</a>, params <a href="https://pkg.go.dev/github.com/anthropics/anthropic-sdk-go/v2">anthropic</a>.<a href="https://pkg.go.dev/github.com/anthropics/anthropic-sdk-go/v2#BetaSkillNewParams">BetaSkillNewParams</a>) (\*<a href="https://pkg.go.dev/github.com/anthropics/anthropic-sdk-go/v2">anthropic</a>.<a href="https://pkg.go.dev/github.com/anthropics/anthropic-sdk-go/v2#BetaSkill">BetaSkill</a>, <a href="https://pkg.go.dev/builtin#error">error</a>)</code>
- <code title="get /v1/skills/{skill_id}">client.Beta.Skills.<a href="https://pkg.go.dev/github.com/anthropics/anthropic-sdk-go/v2#BetaSkillService.Get">Get</a>(ctx <a href="https://pkg.go.dev/context">context</a>.<a href="https://pkg.go.dev/context#Context">Context</a>, skillID <a href="https://pkg.go.dev/builtin#string">string</a>, query <a href="https://pkg.go.dev/github.com/anthropics/anthropic-sdk-go/v2">anthropic</a>.<a href="https://pkg.go.dev/github.com/anthropics/anthropic-sdk-go/v2#BetaSkillGetParams">BetaSkillGetParams</a>) (\*<a href="https://pkg.go.dev/github.com/anthropics/anthropic-sdk-go/v2">anthropic</a>.<a href="https://pkg.go.dev/github.com/anthropics/anthropic-sdk-go/v2#BetaSkill">BetaSkill</a>, <a href="https://pkg.go.dev/builtin#error">error</a>)</code>
- <code title="get /v1/skills">client.Beta.Skills.<a href="https://pkg.go.dev/github.com/anthropics/anthropic-sdk-go/v2#BetaSkillService.List">List</a>(ctx <a href="https://pkg.go.dev/context">context</a>.<a href="https://pkg.go.dev/context#Context">Context</a>, params <a href="https://pkg.go.dev/github.com/anthropics/anthropic-sdk-go/v2">anthropic</a>.<a href="https://pkg.go.dev/github.com/anthropics/anthropic-sdk-go/v2#BetaSkillListParams">BetaSkillListParams</a>) (\*<a href="https://pkg.go.dev/github.com/anthropics/anthropic-sdk-go/v2/packages/pagination">pagination</a>.<a href="https://pkg.go.dev/github.com/anthropics/anthropic-sdk-go/v2/packages/pagination#PageCursor">PageCursor</a>[<a href="https://pkg.go.dev/github.com/anthropics/anthropic-sdk-go/v2">anthropic</a>.<a href="https://pkg.go.dev/github.com/anthropics/anthropic-sdk-go/v2#BetaSkill">BetaSkill</a>], <a href="https://pkg.go.dev/builtin#error">error</a>)</code>
- <code title="delete /v1/skills/{skill_id}">client.Beta.Skills.<a href="https://pkg.go.dev/github.com/anthropics/anthropic-sdk-go/v2#BetaSkillService.Delete">Delete</a>(ctx <a href="https://pkg.go.dev/context">context</a>.<a href="https://pkg.go.dev/context#Context">Context</a>, skillID <a href="https://pkg.go.dev/builtin#string">string</a>, body <a href="https://pkg.go.dev/github.com/anthropics/anthropic-sdk-go/v2">anthropic</a>.<a href="https://pkg.go.dev/github.com/anthropics/anthropic-sdk-go/v2#BetaSkillDeleteParams">BetaSkillDeleteParams</a>) (\*<a href="https://pkg.go.dev/github.com/anthropics/anthropic-sdk-go/v2">anthropic</a>.<a href="https://pkg.go.dev/github.com/anthropics/anthropic-sdk-go/v2#BetaDeletedSkill">BetaDeletedSkill</a>, <a href="https://pkg.go.dev/builtin#error">error</a>)</code>

### Versions

Response Types:

- <a href="https://pkg.go.dev/github.com/anthropics/anthropic-sdk-go/v2">anthropic</a>.<a href="https://pkg.go.dev/github.com/anthropics/anthropic-sdk-go/v2#BetaDeletedSkillVersion">BetaDeletedSkillVersion</a>
- <a href="https://pkg.go.dev/github.com/anthropics/anthropic-sdk-go/v2">anthropic</a>.<a href="https://pkg.go.dev/github.com/anthropics/anthropic-sdk-go/v2#BetaSkillVersion">BetaSkillVersion</a>

Methods:

- <code title="post /v1/skills/{skill_id}/versions">client.Beta.Skills.Versions.<a href="https://pkg.go.dev/github.com/anthropics/anthropic-sdk-go/v2#BetaSkillVersionService.New">New</a>(ctx <a href="https://pkg.go.dev/context">context</a>.<a href="https://pkg.go.dev/context#Context">Context</a>, skillID <a href="https://pkg.go.dev/builtin#string">string</a>, params <a href="https://pkg.go.dev/github.com/anthropics/anthropic-sdk-go/v2">anthropic</a>.<a href="https://pkg.go.dev/github.com/anthropics/anthropic-sdk-go/v2#BetaSkillVersionNewParams">BetaSkillVersionNewParams</a>) (\*<a href="https://pkg.go.dev/github.com/anthropics/anthropic-sdk-go/v2">anthropic</a>.<a href="https://pkg.go.dev/github.com/anthropics/anthropic-sdk-go/v2#BetaSkillVersion">BetaSkillVersion</a>, <a href="https://pkg.go.dev/builtin#error">error</a>)</code>
- <code title="get /v1/skills/{skill_id}/versions/{version}">client.Beta.Skills.Versions.<a href="https://pkg.go.dev/github.com/anthropics/anthropic-sdk-go/v2#BetaSkillVersionService.Get">Get</a>(ctx <a href="https://pkg.go.dev/context">context</a>.<a href="https://pkg.go.dev/context#Context">Context</a>, version <a href="https://pkg.go.dev/builtin#string">string</a>, params <a href="https://pkg.go.dev/github.com/anthropics/anthropic-sdk-go/v2">anthropic</a>.<a href="https://pkg.go.dev/github.com/anthropics/anthropic-sdk-go/v2#BetaSkillVersionGetParams">BetaSkillVersionGetParams</a>) (\*<a href="https://pkg.go.dev/github.com/anthropics/anthropic-sdk-go/v2">anthropic</a>.<a href="https://pkg.go.dev/github.com/anthropics/anthropic-sdk-go/v2#BetaSkillVersion">BetaSkillVersion</a>, <a href="https://pkg.go.dev/builtin#error">error</a>)</code>
- <code title="get /v1/skills/{skill_id}/versions">client.Beta.Skills.Versions.<a href="https://pkg.go.dev/github.com/anthropics/anthropic-sdk-go/v2#BetaSkillVersionService.List">List</a>(ctx <a href="https://pkg.go.dev/context">context</a>.<a href="https://pkg.go.dev/context#Context">Context</a>, skillID <a href="https://pkg.go.dev/builtin#string">string</a>, params <a href="https://pkg.go.dev/github.com/anthropics/anthropic-sdk-go/v2">anthropic</a>.<a href="https://pkg.go.dev/github.com/anthropics/anthropic-sdk-go/v2#BetaSkillVersionListParams">BetaSkillVersionListParams</a>) (\*<a href="https://pkg.go.dev/github.com/anthropics/anthropic-sdk-go/v2/packages/pagination">pagination</a>.<a href="https://pkg.go.dev/github.com/anthropics/anthropic-sdk-go/v2/packages/pagination#PageCursor">PageCursor</a>[<a href="https://pkg.go.dev/github.com/anthropics/anthropic-sdk-go/v2">anthropic</a>.<a href="https://pkg.go.dev/github.com/anthropics/anthropic-sdk-go/v2#BetaSkillVersion">BetaSkillVersion</a>], <a href="https://pkg.go.dev/builtin#error">error</a>)</code>
- <code title="delete /v1/skills/{skill_id}/versions/{version}">client.Beta.Skills.Versions.<a href="https://pkg.go.dev/github.com/anthropics/anthropic-sdk-go/v2#BetaSkillVersionService.Delete">Delete</a>(ctx <a href="https://pkg.go.dev/context">context</a>.<a href="https://pkg.go.dev/context#Context">Context</a>, version <a href="https://pkg.go.dev/builtin#string">string</a>, params <a href="https://pkg.go.dev/github.com/anthropics/anthropic-sdk-go/v2">anthropic</a>.<a href="https://pkg.go.dev/github.com/anthropics/anthropic-sdk-go/v2#BetaSkillVersionDeleteParams">BetaSkillVersionDeleteParams</a>) (\*<a href="https://pkg.go.dev/github.com/anthropics/anthropic-sdk-go/v2">anthropic</a>.<a href="https://pkg.go.dev/github.com/anthropics/anthropic-sdk-go/v2#BetaDeletedSkillVersion">BetaDeletedSkillVersion</a>, <a href="https://pkg.go.dev/builtin#error">error</a>)</code>
- <code title="get /v1/skills/{skill_id}/versions/{version}/content">client.Beta.Skills.Versions.<a href="https://pkg.go.dev/github.com/anthropics/anthropic-sdk-go/v2#BetaSkillVersionService.Download">Download</a>(ctx <a href="https://pkg.go.dev/context">context</a>.<a href="https://pkg.go.dev/context#Context">Context</a>, version <a href="https://pkg.go.dev/builtin#string">string</a>, params <a href="https://pkg.go.dev/github.com/anthropics/anthropic-sdk-go/v2">anthropic</a>.<a href="https://pkg.go.dev/github.com/anthropics/anthropic-sdk-go/v2#BetaSkillVersionDownloadParams">BetaSkillVersionDownloadParams</a>) (\*http.Response, <a href="https://pkg.go.dev/builtin#error">error</a>)</code>

## Webhooks

Response Types:

- <a href="https://pkg.go.dev/github.com/anthropics/anthropic-sdk-go/v2">anthropic</a>.<a href="https://pkg.go.dev/github.com/anthropics/anthropic-sdk-go/v2#BetaWebhookAgentArchivedEventData">BetaWebhookAgentArchivedEventData</a>
- <a href="https://pkg.go.dev/github.com/anthropics/anthropic-sdk-go/v2">anthropic</a>.<a href="https://pkg.go.dev/github.com/anthropics/anthropic-sdk-go/v2#BetaWebhookAgentCreatedEventData">BetaWebhookAgentCreatedEventData</a>
- <a href="https://pkg.go.dev/github.com/anthropics/anthropic-sdk-go/v2">anthropic</a>.<a href="https://pkg.go.dev/github.com/anthropics/anthropic-sdk-go/v2#BetaWebhookAgentDeletedEventData">BetaWebhookAgentDeletedEventData</a>
- <a href="https://pkg.go.dev/github.com/anthropics/anthropic-sdk-go/v2">anthropic</a>.<a href="https://pkg.go.dev/github.com/anthropics/anthropic-sdk-go/v2#BetaWebhookAgentUpdatedEventData">BetaWebhookAgentUpdatedEventData</a>
- <a href="https://pkg.go.dev/github.com/anthropics/anthropic-sdk-go/v2">anthropic</a>.<a href="https://pkg.go.dev/github.com/anthropics/anthropic-sdk-go/v2#BetaWebhookDeploymentArchivedEventData">BetaWebhookDeploymentArchivedEventData</a>
- <a href="https://pkg.go.dev/github.com/anthropics/anthropic-sdk-go/v2">anthropic</a>.<a href="https://pkg.go.dev/github.com/anthropics/anthropic-sdk-go/v2#BetaWebhookDeploymentCreatedEventData">BetaWebhookDeploymentCreatedEventData</a>
- <a href="https://pkg.go.dev/github.com/anthropics/anthropic-sdk-go/v2">anthropic</a>.<a href="https://pkg.go.dev/github.com/anthropics/anthropic-sdk-go/v2#BetaWebhookDeploymentDeletedEventData">BetaWebhookDeploymentDeletedEventData</a>
- <a href="https://pkg.go.dev/github.com/anthropics/anthropic-sdk-go/v2">anthropic</a>.<a href="https://pkg.go.dev/github.com/anthropics/anthropic-sdk-go/v2#BetaWebhookDeploymentPausedEventData">BetaWebhookDeploymentPausedEventData</a>
- <a href="https://pkg.go.dev/github.com/anthropics/anthropic-sdk-go/v2">anthropic</a>.<a href="https://pkg.go.dev/github.com/anthropics/anthropic-sdk-go/v2#BetaWebhookDeploymentRunFailedEventData">BetaWebhookDeploymentRunFailedEventData</a>
- <a href="https://pkg.go.dev/github.com/anthropics/anthropic-sdk-go/v2">anthropic</a>.<a href="https://pkg.go.dev/github.com/anthropics/anthropic-sdk-go/v2#BetaWebhookDeploymentRunStartedEventData">BetaWebhookDeploymentRunStartedEventData</a>
- <a href="https://pkg.go.dev/github.com/anthropics/anthropic-sdk-go/v2">anthropic</a>.<a href="https://pkg.go.dev/github.com/anthropics/anthropic-sdk-go/v2#BetaWebhookDeploymentRunSucceededEventData">BetaWebhookDeploymentRunSucceededEventData</a>
- <a href="https://pkg.go.dev/github.com/anthropics/anthropic-sdk-go/v2">anthropic</a>.<a href="https://pkg.go.dev/github.com/anthropics/anthropic-sdk-go/v2#BetaWebhookDeploymentUnpausedEventData">BetaWebhookDeploymentUnpausedEventData</a>
- <a href="https://pkg.go.dev/github.com/anthropics/anthropic-sdk-go/v2">anthropic</a>.<a href="https://pkg.go.dev/github.com/anthropics/anthropic-sdk-go/v2#BetaWebhookDeploymentUpdatedEventData">BetaWebhookDeploymentUpdatedEventData</a>
- <a href="https://pkg.go.dev/github.com/anthropics/anthropic-sdk-go/v2">anthropic</a>.<a href="https://pkg.go.dev/github.com/anthropics/anthropic-sdk-go/v2#BetaWebhookEnvironmentArchivedEventData">BetaWebhookEnvironmentArchivedEventData</a>
- <a href="https://pkg.go.dev/github.com/anthropics/anthropic-sdk-go/v2">anthropic</a>.<a href="https://pkg.go.dev/github.com/anthropics/anthropic-sdk-go/v2#BetaWebhookEnvironmentCreatedEventData">BetaWebhookEnvironmentCreatedEventData</a>
- <a href="https://pkg.go.dev/github.com/anthropics/anthropic-sdk-go/v2">anthropic</a>.<a href="https://pkg.go.dev/github.com/anthropics/anthropic-sdk-go/v2#BetaWebhookEnvironmentDeletedEventData">BetaWebhookEnvironmentDeletedEventData</a>
- <a href="https://pkg.go.dev/github.com/anthropics/anthropic-sdk-go/v2">anthropic</a>.<a href="https://pkg.go.dev/github.com/anthropics/anthropic-sdk-go/v2#BetaWebhookEnvironmentUpdatedEventData">BetaWebhookEnvironmentUpdatedEventData</a>
- <a href="https://pkg.go.dev/github.com/anthropics/anthropic-sdk-go/v2">anthropic</a>.<a href="https://pkg.go.dev/github.com/anthropics/anthropic-sdk-go/v2#UnwrapWebhookEvent">UnwrapWebhookEvent</a>
- <a href="https://pkg.go.dev/github.com/anthropics/anthropic-sdk-go/v2">anthropic</a>.<a href="https://pkg.go.dev/github.com/anthropics/anthropic-sdk-go/v2#BetaWebhookEventDataUnion">BetaWebhookEventDataUnion</a>
- <a href="https://pkg.go.dev/github.com/anthropics/anthropic-sdk-go/v2">anthropic</a>.<a href="https://pkg.go.dev/github.com/anthropics/anthropic-sdk-go/v2#BetaWebhookExternalKeyFailedEventData">BetaWebhookExternalKeyFailedEventData</a>
- <a href="https://pkg.go.dev/github.com/anthropics/anthropic-sdk-go/v2">anthropic</a>.<a href="https://pkg.go.dev/github.com/anthropics/anthropic-sdk-go/v2#BetaWebhookExternalKeyRecoveredEventData">BetaWebhookExternalKeyRecoveredEventData</a>
- <a href="https://pkg.go.dev/github.com/anthropics/anthropic-sdk-go/v2">anthropic</a>.<a href="https://pkg.go.dev/github.com/anthropics/anthropic-sdk-go/v2#BetaWebhookExternalStorageFailedEventData">BetaWebhookExternalStorageFailedEventData</a>
- <a href="https://pkg.go.dev/github.com/anthropics/anthropic-sdk-go/v2">anthropic</a>.<a href="https://pkg.go.dev/github.com/anthropics/anthropic-sdk-go/v2#BetaWebhookExternalStorageRecoveredEventData">BetaWebhookExternalStorageRecoveredEventData</a>
- <a href="https://pkg.go.dev/github.com/anthropics/anthropic-sdk-go/v2">anthropic</a>.<a href="https://pkg.go.dev/github.com/anthropics/anthropic-sdk-go/v2#BetaWebhookMemoryStoreArchivedEventData">BetaWebhookMemoryStoreArchivedEventData</a>
- <a href="https://pkg.go.dev/github.com/anthropics/anthropic-sdk-go/v2">anthropic</a>.<a href="https://pkg.go.dev/github.com/anthropics/anthropic-sdk-go/v2#BetaWebhookMemoryStoreCreatedEventData">BetaWebhookMemoryStoreCreatedEventData</a>
- <a href="https://pkg.go.dev/github.com/anthropics/anthropic-sdk-go/v2">anthropic</a>.<a href="https://pkg.go.dev/github.com/anthropics/anthropic-sdk-go/v2#BetaWebhookMemoryStoreDeletedEventData">BetaWebhookMemoryStoreDeletedEventData</a>
- <a href="https://pkg.go.dev/github.com/anthropics/anthropic-sdk-go/v2">anthropic</a>.<a href="https://pkg.go.dev/github.com/anthropics/anthropic-sdk-go/v2#BetaWebhookSessionArchivedEventData">BetaWebhookSessionArchivedEventData</a>
- <a href="https://pkg.go.dev/github.com/anthropics/anthropic-sdk-go/v2">anthropic</a>.<a href="https://pkg.go.dev/github.com/anthropics/anthropic-sdk-go/v2#BetaWebhookSessionBudgetReachedEventData">BetaWebhookSessionBudgetReachedEventData</a>
- <a href="https://pkg.go.dev/github.com/anthropics/anthropic-sdk-go/v2">anthropic</a>.<a href="https://pkg.go.dev/github.com/anthropics/anthropic-sdk-go/v2#BetaWebhookSessionCreatedEventData">BetaWebhookSessionCreatedEventData</a>
- <a href="https://pkg.go.dev/github.com/anthropics/anthropic-sdk-go/v2">anthropic</a>.<a href="https://pkg.go.dev/github.com/anthropics/anthropic-sdk-go/v2#BetaWebhookSessionDeletedEventData">BetaWebhookSessionDeletedEventData</a>
- <a href="https://pkg.go.dev/github.com/anthropics/anthropic-sdk-go/v2">anthropic</a>.<a href="https://pkg.go.dev/github.com/anthropics/anthropic-sdk-go/v2#BetaWebhookSessionIdledEventData">BetaWebhookSessionIdledEventData</a>
- <a href="https://pkg.go.dev/github.com/anthropics/anthropic-sdk-go/v2">anthropic</a>.<a href="https://pkg.go.dev/github.com/anthropics/anthropic-sdk-go/v2#BetaWebhookSessionOutcomeEvaluationEndedEventData">BetaWebhookSessionOutcomeEvaluationEndedEventData</a>
- <a href="https://pkg.go.dev/github.com/anthropics/anthropic-sdk-go/v2">anthropic</a>.<a href="https://pkg.go.dev/github.com/anthropics/anthropic-sdk-go/v2#BetaWebhookSessionPendingEventData">BetaWebhookSessionPendingEventData</a>
- <a href="https://pkg.go.dev/github.com/anthropics/anthropic-sdk-go/v2">anthropic</a>.<a href="https://pkg.go.dev/github.com/anthropics/anthropic-sdk-go/v2#BetaWebhookSessionRequiresActionEventData">BetaWebhookSessionRequiresActionEventData</a>
- <a href="https://pkg.go.dev/github.com/anthropics/anthropic-sdk-go/v2">anthropic</a>.<a href="https://pkg.go.dev/github.com/anthropics/anthropic-sdk-go/v2#BetaWebhookSessionRunningEventData">BetaWebhookSessionRunningEventData</a>
- <a href="https://pkg.go.dev/github.com/anthropics/anthropic-sdk-go/v2">anthropic</a>.<a href="https://pkg.go.dev/github.com/anthropics/anthropic-sdk-go/v2#BetaWebhookSessionStatusIdledEventData">BetaWebhookSessionStatusIdledEventData</a>
- <a href="https://pkg.go.dev/github.com/anthropics/anthropic-sdk-go/v2">anthropic</a>.<a href="https://pkg.go.dev/github.com/anthropics/anthropic-sdk-go/v2#BetaWebhookSessionStatusRescheduledEventData">BetaWebhookSessionStatusRescheduledEventData</a>
- <a href="https://pkg.go.dev/github.com/anthropics/anthropic-sdk-go/v2">anthropic</a>.<a href="https://pkg.go.dev/github.com/anthropics/anthropic-sdk-go/v2#BetaWebhookSessionStatusRunStartedEventData">BetaWebhookSessionStatusRunStartedEventData</a>
- <a href="https://pkg.go.dev/github.com/anthropics/anthropic-sdk-go/v2">anthropic</a>.<a href="https://pkg.go.dev/github.com/anthropics/anthropic-sdk-go/v2#BetaWebhookSessionStatusTerminatedEventData">BetaWebhookSessionStatusTerminatedEventData</a>
- <a href="https://pkg.go.dev/github.com/anthropics/anthropic-sdk-go/v2">anthropic</a>.<a href="https://pkg.go.dev/github.com/anthropics/anthropic-sdk-go/v2#BetaWebhookSessionThreadCreatedEventData">BetaWebhookSessionThreadCreatedEventData</a>
- <a href="https://pkg.go.dev/github.com/anthropics/anthropic-sdk-go/v2">anthropic</a>.<a href="https://pkg.go.dev/github.com/anthropics/anthropic-sdk-go/v2#BetaWebhookSessionThreadIdledEventData">BetaWebhookSessionThreadIdledEventData</a>
- <a href="https://pkg.go.dev/github.com/anthropics/anthropic-sdk-go/v2">anthropic</a>.<a href="https://pkg.go.dev/github.com/anthropics/anthropic-sdk-go/v2#BetaWebhookSessionThreadTerminatedEventData">BetaWebhookSessionThreadTerminatedEventData</a>
- <a href="https://pkg.go.dev/github.com/anthropics/anthropic-sdk-go/v2">anthropic</a>.<a href="https://pkg.go.dev/github.com/anthropics/anthropic-sdk-go/v2#BetaWebhookSessionUpdatedEventData">BetaWebhookSessionUpdatedEventData</a>
- <a href="https://pkg.go.dev/github.com/anthropics/anthropic-sdk-go/v2">anthropic</a>.<a href="https://pkg.go.dev/github.com/anthropics/anthropic-sdk-go/v2#BetaWebhookUserProfileEnforcementActionOpenedEventData">BetaWebhookUserProfileEnforcementActionOpenedEventData</a>
- <a href="https://pkg.go.dev/github.com/anthropics/anthropic-sdk-go/v2">anthropic</a>.<a href="https://pkg.go.dev/github.com/anthropics/anthropic-sdk-go/v2#BetaWebhookUserProfileEnforcementActionResolvedEventData">BetaWebhookUserProfileEnforcementActionResolvedEventData</a>
- <a href="https://pkg.go.dev/github.com/anthropics/anthropic-sdk-go/v2">anthropic</a>.<a href="https://pkg.go.dev/github.com/anthropics/anthropic-sdk-go/v2#BetaWebhookUserProfileProgramStatusUpdatedEventData">BetaWebhookUserProfileProgramStatusUpdatedEventData</a>
- <a href="https://pkg.go.dev/github.com/anthropics/anthropic-sdk-go/v2">anthropic</a>.<a href="https://pkg.go.dev/github.com/anthropics/anthropic-sdk-go/v2#BetaWebhookVaultArchivedEventData">BetaWebhookVaultArchivedEventData</a>
- <a href="https://pkg.go.dev/github.com/anthropics/anthropic-sdk-go/v2">anthropic</a>.<a href="https://pkg.go.dev/github.com/anthropics/anthropic-sdk-go/v2#BetaWebhookVaultCreatedEventData">BetaWebhookVaultCreatedEventData</a>
- <a href="https://pkg.go.dev/github.com/anthropics/anthropic-sdk-go/v2">anthropic</a>.<a href="https://pkg.go.dev/github.com/anthropics/anthropic-sdk-go/v2#BetaWebhookVaultCredentialArchivedEventData">BetaWebhookVaultCredentialArchivedEventData</a>
- <a href="https://pkg.go.dev/github.com/anthropics/anthropic-sdk-go/v2">anthropic</a>.<a href="https://pkg.go.dev/github.com/anthropics/anthropic-sdk-go/v2#BetaWebhookVaultCredentialCreatedEventData">BetaWebhookVaultCredentialCreatedEventData</a>
- <a href="https://pkg.go.dev/github.com/anthropics/anthropic-sdk-go/v2">anthropic</a>.<a href="https://pkg.go.dev/github.com/anthropics/anthropic-sdk-go/v2#BetaWebhookVaultCredentialDeletedEventData">BetaWebhookVaultCredentialDeletedEventData</a>
- <a href="https://pkg.go.dev/github.com/anthropics/anthropic-sdk-go/v2">anthropic</a>.<a href="https://pkg.go.dev/github.com/anthropics/anthropic-sdk-go/v2#BetaWebhookVaultCredentialRefreshFailedEventData">BetaWebhookVaultCredentialRefreshFailedEventData</a>
- <a href="https://pkg.go.dev/github.com/anthropics/anthropic-sdk-go/v2">anthropic</a>.<a href="https://pkg.go.dev/github.com/anthropics/anthropic-sdk-go/v2#BetaWebhookVaultDeletedEventData">BetaWebhookVaultDeletedEventData</a>

## UserProfiles

Params Types:

- <a href="https://pkg.go.dev/github.com/anthropics/anthropic-sdk-go/v2">anthropic</a>.<a href="https://pkg.go.dev/github.com/anthropics/anthropic-sdk-go/v2#BetaUserProfileEnforcementStatus">BetaUserProfileEnforcementStatus</a>
- <a href="https://pkg.go.dev/github.com/anthropics/anthropic-sdk-go/v2">anthropic</a>.<a href="https://pkg.go.dev/github.com/anthropics/anthropic-sdk-go/v2#BetaUserProfileExternalUserDetailsParams">BetaUserProfileExternalUserDetailsParams</a>
- <a href="https://pkg.go.dev/github.com/anthropics/anthropic-sdk-go/v2">anthropic</a>.<a href="https://pkg.go.dev/github.com/anthropics/anthropic-sdk-go/v2#BetaUserProfilePolicyAttestationDefinitionParam">BetaUserProfilePolicyAttestationDefinitionParam</a>
- <a href="https://pkg.go.dev/github.com/anthropics/anthropic-sdk-go/v2">anthropic</a>.<a href="https://pkg.go.dev/github.com/anthropics/anthropic-sdk-go/v2#BetaUserProfilePolicyAttestationListMatchParam">BetaUserProfilePolicyAttestationListMatchParam</a>
- <a href="https://pkg.go.dev/github.com/anthropics/anthropic-sdk-go/v2">anthropic</a>.<a href="https://pkg.go.dev/github.com/anthropics/anthropic-sdk-go/v2#BetaUserProfilePolicyAttestationParamsUnion">BetaUserProfilePolicyAttestationParamsUnion</a>

Response Types:

- <a href="https://pkg.go.dev/github.com/anthropics/anthropic-sdk-go/v2">anthropic</a>.<a href="https://pkg.go.dev/github.com/anthropics/anthropic-sdk-go/v2#BetaDeletedUserProfile">BetaDeletedUserProfile</a>
- <a href="https://pkg.go.dev/github.com/anthropics/anthropic-sdk-go/v2">anthropic</a>.<a href="https://pkg.go.dev/github.com/anthropics/anthropic-sdk-go/v2#BetaUserProfile">BetaUserProfile</a>
- <a href="https://pkg.go.dev/github.com/anthropics/anthropic-sdk-go/v2">anthropic</a>.<a href="https://pkg.go.dev/github.com/anthropics/anthropic-sdk-go/v2#BetaUserProfileCyberProgram">BetaUserProfileCyberProgram</a>
- <a href="https://pkg.go.dev/github.com/anthropics/anthropic-sdk-go/v2">anthropic</a>.<a href="https://pkg.go.dev/github.com/anthropics/anthropic-sdk-go/v2#BetaUserProfileCyberRequirements">BetaUserProfileCyberRequirements</a>
- <a href="https://pkg.go.dev/github.com/anthropics/anthropic-sdk-go/v2">anthropic</a>.<a href="https://pkg.go.dev/github.com/anthropics/anthropic-sdk-go/v2#BetaUserProfileCyberTier">BetaUserProfileCyberTier</a>
- <a href="https://pkg.go.dev/github.com/anthropics/anthropic-sdk-go/v2">anthropic</a>.<a href="https://pkg.go.dev/github.com/anthropics/anthropic-sdk-go/v2#BetaUserProfileEfsFeature">BetaUserProfileEfsFeature</a>
- <a href="https://pkg.go.dev/github.com/anthropics/anthropic-sdk-go/v2">anthropic</a>.<a href="https://pkg.go.dev/github.com/anthropics/anthropic-sdk-go/v2#BetaUserProfileEfsProgram">BetaUserProfileEfsProgram</a>
- <a href="https://pkg.go.dev/github.com/anthropics/anthropic-sdk-go/v2">anthropic</a>.<a href="https://pkg.go.dev/github.com/anthropics/anthropic-sdk-go/v2#BetaUserProfileEnforcementActionUnion">BetaUserProfileEnforcementActionUnion</a>
- <a href="https://pkg.go.dev/github.com/anthropics/anthropic-sdk-go/v2">anthropic</a>.<a href="https://pkg.go.dev/github.com/anthropics/anthropic-sdk-go/v2#BetaUserProfileEnforcementActionBan">BetaUserProfileEnforcementActionBan</a>
- <a href="https://pkg.go.dev/github.com/anthropics/anthropic-sdk-go/v2">anthropic</a>.<a href="https://pkg.go.dev/github.com/anthropics/anthropic-sdk-go/v2#BetaUserProfileEnforcementActionNextStep">BetaUserProfileEnforcementActionNextStep</a>
- <a href="https://pkg.go.dev/github.com/anthropics/anthropic-sdk-go/v2">anthropic</a>.<a href="https://pkg.go.dev/github.com/anthropics/anthropic-sdk-go/v2#BetaUserProfileEnforcementActionReason">BetaUserProfileEnforcementActionReason</a>
- <a href="https://pkg.go.dev/github.com/anthropics/anthropic-sdk-go/v2">anthropic</a>.<a href="https://pkg.go.dev/github.com/anthropics/anthropic-sdk-go/v2#BetaUserProfileEnforcementActionRestriction">BetaUserProfileEnforcementActionRestriction</a>
- <a href="https://pkg.go.dev/github.com/anthropics/anthropic-sdk-go/v2">anthropic</a>.<a href="https://pkg.go.dev/github.com/anthropics/anthropic-sdk-go/v2#BetaUserProfileEnforcementStatus">BetaUserProfileEnforcementStatus</a>
- <a href="https://pkg.go.dev/github.com/anthropics/anthropic-sdk-go/v2">anthropic</a>.<a href="https://pkg.go.dev/github.com/anthropics/anthropic-sdk-go/v2#BetaUserProfileEnrollmentURL">BetaUserProfileEnrollmentURL</a>
- <a href="https://pkg.go.dev/github.com/anthropics/anthropic-sdk-go/v2">anthropic</a>.<a href="https://pkg.go.dev/github.com/anthropics/anthropic-sdk-go/v2#BetaUserProfileExternalUserDetails">BetaUserProfileExternalUserDetails</a>
- <a href="https://pkg.go.dev/github.com/anthropics/anthropic-sdk-go/v2">anthropic</a>.<a href="https://pkg.go.dev/github.com/anthropics/anthropic-sdk-go/v2#BetaUserProfilePolicyAttestationUnion">BetaUserProfilePolicyAttestationUnion</a>
- <a href="https://pkg.go.dev/github.com/anthropics/anthropic-sdk-go/v2">anthropic</a>.<a href="https://pkg.go.dev/github.com/anthropics/anthropic-sdk-go/v2#BetaUserProfilePolicyAttestationDefinition">BetaUserProfilePolicyAttestationDefinition</a>
- <a href="https://pkg.go.dev/github.com/anthropics/anthropic-sdk-go/v2">anthropic</a>.<a href="https://pkg.go.dev/github.com/anthropics/anthropic-sdk-go/v2#BetaUserProfilePolicyAttestationListMatch">BetaUserProfilePolicyAttestationListMatch</a>
- <a href="https://pkg.go.dev/github.com/anthropics/anthropic-sdk-go/v2">anthropic</a>.<a href="https://pkg.go.dev/github.com/anthropics/anthropic-sdk-go/v2#BetaUserProfilePolicyAttestationUnspecified">BetaUserProfilePolicyAttestationUnspecified</a>
- <a href="https://pkg.go.dev/github.com/anthropics/anthropic-sdk-go/v2">anthropic</a>.<a href="https://pkg.go.dev/github.com/anthropics/anthropic-sdk-go/v2#BetaUserProfileProgramStatus">BetaUserProfileProgramStatus</a>
- <a href="https://pkg.go.dev/github.com/anthropics/anthropic-sdk-go/v2">anthropic</a>.<a href="https://pkg.go.dev/github.com/anthropics/anthropic-sdk-go/v2#BetaUserProfilePrograms">BetaUserProfilePrograms</a>

Methods:

- <code title="post /v1/user_profiles">client.Beta.UserProfiles.<a href="https://pkg.go.dev/github.com/anthropics/anthropic-sdk-go/v2#BetaUserProfileService.New">New</a>(ctx <a href="https://pkg.go.dev/context">context</a>.<a href="https://pkg.go.dev/context#Context">Context</a>, params <a href="https://pkg.go.dev/github.com/anthropics/anthropic-sdk-go/v2">anthropic</a>.<a href="https://pkg.go.dev/github.com/anthropics/anthropic-sdk-go/v2#BetaUserProfileNewParams">BetaUserProfileNewParams</a>) (\*<a href="https://pkg.go.dev/github.com/anthropics/anthropic-sdk-go/v2">anthropic</a>.<a href="https://pkg.go.dev/github.com/anthropics/anthropic-sdk-go/v2#BetaUserProfile">BetaUserProfile</a>, <a href="https://pkg.go.dev/builtin#error">error</a>)</code>
- <code title="get /v1/user_profiles/{user_profile_id}">client.Beta.UserProfiles.<a href="https://pkg.go.dev/github.com/anthropics/anthropic-sdk-go/v2#BetaUserProfileService.Get">Get</a>(ctx <a href="https://pkg.go.dev/context">context</a>.<a href="https://pkg.go.dev/context#Context">Context</a>, userProfileID <a href="https://pkg.go.dev/builtin#string">string</a>, query <a href="https://pkg.go.dev/github.com/anthropics/anthropic-sdk-go/v2">anthropic</a>.<a href="https://pkg.go.dev/github.com/anthropics/anthropic-sdk-go/v2#BetaUserProfileGetParams">BetaUserProfileGetParams</a>) (\*<a href="https://pkg.go.dev/github.com/anthropics/anthropic-sdk-go/v2">anthropic</a>.<a href="https://pkg.go.dev/github.com/anthropics/anthropic-sdk-go/v2#BetaUserProfile">BetaUserProfile</a>, <a href="https://pkg.go.dev/builtin#error">error</a>)</code>
- <code title="post /v1/user_profiles/{user_profile_id}">client.Beta.UserProfiles.<a href="https://pkg.go.dev/github.com/anthropics/anthropic-sdk-go/v2#BetaUserProfileService.Update">Update</a>(ctx <a href="https://pkg.go.dev/context">context</a>.<a href="https://pkg.go.dev/context#Context">Context</a>, userProfileID <a href="https://pkg.go.dev/builtin#string">string</a>, params <a href="https://pkg.go.dev/github.com/anthropics/anthropic-sdk-go/v2">anthropic</a>.<a href="https://pkg.go.dev/github.com/anthropics/anthropic-sdk-go/v2#BetaUserProfileUpdateParams">BetaUserProfileUpdateParams</a>) (\*<a href="https://pkg.go.dev/github.com/anthropics/anthropic-sdk-go/v2">anthropic</a>.<a href="https://pkg.go.dev/github.com/anthropics/anthropic-sdk-go/v2#BetaUserProfile">BetaUserProfile</a>, <a href="https://pkg.go.dev/builtin#error">error</a>)</code>
- <code title="get /v1/user_profiles">client.Beta.UserProfiles.<a href="https://pkg.go.dev/github.com/anthropics/anthropic-sdk-go/v2#BetaUserProfileService.List">List</a>(ctx <a href="https://pkg.go.dev/context">context</a>.<a href="https://pkg.go.dev/context#Context">Context</a>, params <a href="https://pkg.go.dev/github.com/anthropics/anthropic-sdk-go/v2">anthropic</a>.<a href="https://pkg.go.dev/github.com/anthropics/anthropic-sdk-go/v2#BetaUserProfileListParams">BetaUserProfileListParams</a>) (\*<a href="https://pkg.go.dev/github.com/anthropics/anthropic-sdk-go/v2/packages/pagination">pagination</a>.<a href="https://pkg.go.dev/github.com/anthropics/anthropic-sdk-go/v2/packages/pagination#PageCursor">PageCursor</a>[<a href="https://pkg.go.dev/github.com/anthropics/anthropic-sdk-go/v2">anthropic</a>.<a href="https://pkg.go.dev/github.com/anthropics/anthropic-sdk-go/v2#BetaUserProfile">BetaUserProfile</a>], <a href="https://pkg.go.dev/builtin#error">error</a>)</code>
- <code title="delete /v1/user_profiles/{user_profile_id}">client.Beta.UserProfiles.<a href="https://pkg.go.dev/github.com/anthropics/anthropic-sdk-go/v2#BetaUserProfileService.Delete">Delete</a>(ctx <a href="https://pkg.go.dev/context">context</a>.<a href="https://pkg.go.dev/context#Context">Context</a>, userProfileID <a href="https://pkg.go.dev/builtin#string">string</a>, body <a href="https://pkg.go.dev/github.com/anthropics/anthropic-sdk-go/v2">anthropic</a>.<a href="https://pkg.go.dev/github.com/anthropics/anthropic-sdk-go/v2#BetaUserProfileDeleteParams">BetaUserProfileDeleteParams</a>) (\*<a href="https://pkg.go.dev/github.com/anthropics/anthropic-sdk-go/v2">anthropic</a>.<a href="https://pkg.go.dev/github.com/anthropics/anthropic-sdk-go/v2#BetaDeletedUserProfile">BetaDeletedUserProfile</a>, <a href="https://pkg.go.dev/builtin#error">error</a>)</code>
- <code title="post /v1/user_profiles/{user_profile_id}/enrollment_url">client.Beta.UserProfiles.<a href="https://pkg.go.dev/github.com/anthropics/anthropic-sdk-go/v2#BetaUserProfileService.NewEnrollmentURL">NewEnrollmentURL</a>(ctx <a href="https://pkg.go.dev/context">context</a>.<a href="https://pkg.go.dev/context#Context">Context</a>, userProfileID <a href="https://pkg.go.dev/builtin#string">string</a>, body <a href="https://pkg.go.dev/github.com/anthropics/anthropic-sdk-go/v2">anthropic</a>.<a href="https://pkg.go.dev/github.com/anthropics/anthropic-sdk-go/v2#BetaUserProfileNewEnrollmentURLParams">BetaUserProfileNewEnrollmentURLParams</a>) (\*<a href="https://pkg.go.dev/github.com/anthropics/anthropic-sdk-go/v2">anthropic</a>.<a href="https://pkg.go.dev/github.com/anthropics/anthropic-sdk-go/v2#BetaUserProfileEnrollmentURL">BetaUserProfileEnrollmentURL</a>, <a href="https://pkg.go.dev/builtin#error">error</a>)</code>

### ActionURLs

Params Types:

- <a href="https://pkg.go.dev/github.com/anthropics/anthropic-sdk-go/v2">anthropic</a>.<a href="https://pkg.go.dev/github.com/anthropics/anthropic-sdk-go/v2#BetaUserProfileActionUnionParam">BetaUserProfileActionUnionParam</a>
- <a href="https://pkg.go.dev/github.com/anthropics/anthropic-sdk-go/v2">anthropic</a>.<a href="https://pkg.go.dev/github.com/anthropics/anthropic-sdk-go/v2#BetaUserProfileEnrollEndUserActionParam">BetaUserProfileEnrollEndUserActionParam</a>

Response Types:

- <a href="https://pkg.go.dev/github.com/anthropics/anthropic-sdk-go/v2">anthropic</a>.<a href="https://pkg.go.dev/github.com/anthropics/anthropic-sdk-go/v2#BetaUserProfileActionURL">BetaUserProfileActionURL</a>

Methods:

- <code title="post /v1/user_profiles/{user_profile_id}/action_urls">client.Beta.UserProfiles.ActionURLs.<a href="https://pkg.go.dev/github.com/anthropics/anthropic-sdk-go/v2#BetaUserProfileActionURLService.New">New</a>(ctx <a href="https://pkg.go.dev/context">context</a>.<a href="https://pkg.go.dev/context#Context">Context</a>, userProfileID <a href="https://pkg.go.dev/builtin#string">string</a>, params <a href="https://pkg.go.dev/github.com/anthropics/anthropic-sdk-go/v2">anthropic</a>.<a href="https://pkg.go.dev/github.com/anthropics/anthropic-sdk-go/v2#BetaUserProfileActionURLNewParams">BetaUserProfileActionURLNewParams</a>) (\*<a href="https://pkg.go.dev/github.com/anthropics/anthropic-sdk-go/v2">anthropic</a>.<a href="https://pkg.go.dev/github.com/anthropics/anthropic-sdk-go/v2#BetaUserProfileActionURL">BetaUserProfileActionURL</a>, <a href="https://pkg.go.dev/builtin#error">error</a>)</code>

### EligibilityLists

Response Types:

- <a href="https://pkg.go.dev/github.com/anthropics/anthropic-sdk-go/v2">anthropic</a>.<a href="https://pkg.go.dev/github.com/anthropics/anthropic-sdk-go/v2#BetaEligibilityList">BetaEligibilityList</a>
- <a href="https://pkg.go.dev/github.com/anthropics/anthropic-sdk-go/v2">anthropic</a>.<a href="https://pkg.go.dev/github.com/anthropics/anthropic-sdk-go/v2#BetaEligibilityListFile">BetaEligibilityListFile</a>
- <a href="https://pkg.go.dev/github.com/anthropics/anthropic-sdk-go/v2">anthropic</a>.<a href="https://pkg.go.dev/github.com/anthropics/anthropic-sdk-go/v2#BetaEligibilityListFileRetiredErrorDetails">BetaEligibilityListFileRetiredErrorDetails</a>
- <a href="https://pkg.go.dev/github.com/anthropics/anthropic-sdk-go/v2">anthropic</a>.<a href="https://pkg.go.dev/github.com/anthropics/anthropic-sdk-go/v2#BetaEligibilityListNotFoundErrorDetails">BetaEligibilityListNotFoundErrorDetails</a>

Methods:

- <code title="get /v1/user_profiles/eligibility_lists/{eligibility_list_id}">client.Beta.UserProfiles.EligibilityLists.<a href="https://pkg.go.dev/github.com/anthropics/anthropic-sdk-go/v2#BetaUserProfileEligibilityListService.Get">Get</a>(ctx <a href="https://pkg.go.dev/context">context</a>.<a href="https://pkg.go.dev/context#Context">Context</a>, eligibilityListID <a href="https://pkg.go.dev/builtin#string">string</a>, query <a href="https://pkg.go.dev/github.com/anthropics/anthropic-sdk-go/v2">anthropic</a>.<a href="https://pkg.go.dev/github.com/anthropics/anthropic-sdk-go/v2#BetaUserProfileEligibilityListGetParams">BetaUserProfileEligibilityListGetParams</a>) (\*<a href="https://pkg.go.dev/github.com/anthropics/anthropic-sdk-go/v2">anthropic</a>.<a href="https://pkg.go.dev/github.com/anthropics/anthropic-sdk-go/v2#BetaEligibilityList">BetaEligibilityList</a>, <a href="https://pkg.go.dev/builtin#error">error</a>)</code>
- <code title="get /v1/user_profiles/eligibility_lists">client.Beta.UserProfiles.EligibilityLists.<a href="https://pkg.go.dev/github.com/anthropics/anthropic-sdk-go/v2#BetaUserProfileEligibilityListService.List">List</a>(ctx <a href="https://pkg.go.dev/context">context</a>.<a href="https://pkg.go.dev/context#Context">Context</a>, params <a href="https://pkg.go.dev/github.com/anthropics/anthropic-sdk-go/v2">anthropic</a>.<a href="https://pkg.go.dev/github.com/anthropics/anthropic-sdk-go/v2#BetaUserProfileEligibilityListListParams">BetaUserProfileEligibilityListListParams</a>) (\*<a href="https://pkg.go.dev/github.com/anthropics/anthropic-sdk-go/v2/packages/pagination">pagination</a>.<a href="https://pkg.go.dev/github.com/anthropics/anthropic-sdk-go/v2/packages/pagination#PageCursor">PageCursor</a>[<a href="https://pkg.go.dev/github.com/anthropics/anthropic-sdk-go/v2">anthropic</a>.<a href="https://pkg.go.dev/github.com/anthropics/anthropic-sdk-go/v2#BetaEligibilityList">BetaEligibilityList</a>], <a href="https://pkg.go.dev/builtin#error">error</a>)</code>
- <code title="get /v1/user_profiles/eligibility_lists/{eligibility_list_id}/content">client.Beta.UserProfiles.EligibilityLists.<a href="https://pkg.go.dev/github.com/anthropics/anthropic-sdk-go/v2#BetaUserProfileEligibilityListService.Download">Download</a>(ctx <a href="https://pkg.go.dev/context">context</a>.<a href="https://pkg.go.dev/context#Context">Context</a>, eligibilityListID <a href="https://pkg.go.dev/builtin#string">string</a>, query <a href="https://pkg.go.dev/github.com/anthropics/anthropic-sdk-go/v2">anthropic</a>.<a href="https://pkg.go.dev/github.com/anthropics/anthropic-sdk-go/v2#BetaUserProfileEligibilityListDownloadParams">BetaUserProfileEligibilityListDownloadParams</a>) (\*http.Response, <a href="https://pkg.go.dev/builtin#error">error</a>)</code>

### Providers

#### Google

##### DataControls

Params Types:

- <a href="https://pkg.go.dev/github.com/anthropics/anthropic-sdk-go/v2">anthropic</a>.<a href="https://pkg.go.dev/github.com/anthropics/anthropic-sdk-go/v2#BetaGoogleManagedBucketReferenceParam">BetaGoogleManagedBucketReferenceParam</a>
- <a href="https://pkg.go.dev/github.com/anthropics/anthropic-sdk-go/v2">anthropic</a>.<a href="https://pkg.go.dev/github.com/anthropics/anthropic-sdk-go/v2#BetaGoogleManagedCMEKControlParamsUnion">BetaGoogleManagedCMEKControlParamsUnion</a>
- <a href="https://pkg.go.dev/github.com/anthropics/anthropic-sdk-go/v2">anthropic</a>.<a href="https://pkg.go.dev/github.com/anthropics/anthropic-sdk-go/v2#BetaGoogleManagedCMEKDisabledParams">BetaGoogleManagedCMEKDisabledParams</a>
- <a href="https://pkg.go.dev/github.com/anthropics/anthropic-sdk-go/v2">anthropic</a>.<a href="https://pkg.go.dev/github.com/anthropics/anthropic-sdk-go/v2#BetaGoogleManagedCMEKEnabledParams">BetaGoogleManagedCMEKEnabledParams</a>
- <a href="https://pkg.go.dev/github.com/anthropics/anthropic-sdk-go/v2">anthropic</a>.<a href="https://pkg.go.dev/github.com/anthropics/anthropic-sdk-go/v2#BetaGoogleManagedStorageControlParamsUnion">BetaGoogleManagedStorageControlParamsUnion</a>
- <a href="https://pkg.go.dev/github.com/anthropics/anthropic-sdk-go/v2">anthropic</a>.<a href="https://pkg.go.dev/github.com/anthropics/anthropic-sdk-go/v2#BetaGoogleManagedStorageDisabledParams">BetaGoogleManagedStorageDisabledParams</a>
- <a href="https://pkg.go.dev/github.com/anthropics/anthropic-sdk-go/v2">anthropic</a>.<a href="https://pkg.go.dev/github.com/anthropics/anthropic-sdk-go/v2#BetaGoogleManagedStorageEnabledParams">BetaGoogleManagedStorageEnabledParams</a>

Response Types:

- <a href="https://pkg.go.dev/github.com/anthropics/anthropic-sdk-go/v2">anthropic</a>.<a href="https://pkg.go.dev/github.com/anthropics/anthropic-sdk-go/v2#BetaGoogleManagedBucketReference">BetaGoogleManagedBucketReference</a>
- <a href="https://pkg.go.dev/github.com/anthropics/anthropic-sdk-go/v2">anthropic</a>.<a href="https://pkg.go.dev/github.com/anthropics/anthropic-sdk-go/v2#BetaGoogleManagedCMEKControlUnion">BetaGoogleManagedCMEKControlUnion</a>
- <a href="https://pkg.go.dev/github.com/anthropics/anthropic-sdk-go/v2">anthropic</a>.<a href="https://pkg.go.dev/github.com/anthropics/anthropic-sdk-go/v2#BetaGoogleManagedCMEKDisabled">BetaGoogleManagedCMEKDisabled</a>
- <a href="https://pkg.go.dev/github.com/anthropics/anthropic-sdk-go/v2">anthropic</a>.<a href="https://pkg.go.dev/github.com/anthropics/anthropic-sdk-go/v2#BetaGoogleManagedCMEKEnabled">BetaGoogleManagedCMEKEnabled</a>
- <a href="https://pkg.go.dev/github.com/anthropics/anthropic-sdk-go/v2">anthropic</a>.<a href="https://pkg.go.dev/github.com/anthropics/anthropic-sdk-go/v2#BetaGoogleManagedCMEKRegionActive">BetaGoogleManagedCMEKRegionActive</a>
- <a href="https://pkg.go.dev/github.com/anthropics/anthropic-sdk-go/v2">anthropic</a>.<a href="https://pkg.go.dev/github.com/anthropics/anthropic-sdk-go/v2#BetaGoogleManagedCMEKRegionFailed">BetaGoogleManagedCMEKRegionFailed</a>
- <a href="https://pkg.go.dev/github.com/anthropics/anthropic-sdk-go/v2">anthropic</a>.<a href="https://pkg.go.dev/github.com/anthropics/anthropic-sdk-go/v2#BetaGoogleManagedCMEKRegionNotConfigured">BetaGoogleManagedCMEKRegionNotConfigured</a>
- <a href="https://pkg.go.dev/github.com/anthropics/anthropic-sdk-go/v2">anthropic</a>.<a href="https://pkg.go.dev/github.com/anthropics/anthropic-sdk-go/v2#BetaGoogleManagedCMEKRegionPending">BetaGoogleManagedCMEKRegionPending</a>
- <a href="https://pkg.go.dev/github.com/anthropics/anthropic-sdk-go/v2">anthropic</a>.<a href="https://pkg.go.dev/github.com/anthropics/anthropic-sdk-go/v2#BetaGoogleManagedCMEKRegionStatusUnion">BetaGoogleManagedCMEKRegionStatusUnion</a>
- <a href="https://pkg.go.dev/github.com/anthropics/anthropic-sdk-go/v2">anthropic</a>.<a href="https://pkg.go.dev/github.com/anthropics/anthropic-sdk-go/v2#BetaGoogleManagedCMEKRegionSuspended">BetaGoogleManagedCMEKRegionSuspended</a>
- <a href="https://pkg.go.dev/github.com/anthropics/anthropic-sdk-go/v2">anthropic</a>.<a href="https://pkg.go.dev/github.com/anthropics/anthropic-sdk-go/v2#BetaGoogleManagedDataControls">BetaGoogleManagedDataControls</a>
- <a href="https://pkg.go.dev/github.com/anthropics/anthropic-sdk-go/v2">anthropic</a>.<a href="https://pkg.go.dev/github.com/anthropics/anthropic-sdk-go/v2#BetaGoogleManagedRetiredBucket">BetaGoogleManagedRetiredBucket</a>
- <a href="https://pkg.go.dev/github.com/anthropics/anthropic-sdk-go/v2">anthropic</a>.<a href="https://pkg.go.dev/github.com/anthropics/anthropic-sdk-go/v2#BetaGoogleManagedRetiredKey">BetaGoogleManagedRetiredKey</a>
- <a href="https://pkg.go.dev/github.com/anthropics/anthropic-sdk-go/v2">anthropic</a>.<a href="https://pkg.go.dev/github.com/anthropics/anthropic-sdk-go/v2#BetaGoogleManagedStorageBucket">BetaGoogleManagedStorageBucket</a>
- <a href="https://pkg.go.dev/github.com/anthropics/anthropic-sdk-go/v2">anthropic</a>.<a href="https://pkg.go.dev/github.com/anthropics/anthropic-sdk-go/v2#BetaGoogleManagedStorageControlUnion">BetaGoogleManagedStorageControlUnion</a>
- <a href="https://pkg.go.dev/github.com/anthropics/anthropic-sdk-go/v2">anthropic</a>.<a href="https://pkg.go.dev/github.com/anthropics/anthropic-sdk-go/v2#BetaGoogleManagedStorageDisabled">BetaGoogleManagedStorageDisabled</a>
- <a href="https://pkg.go.dev/github.com/anthropics/anthropic-sdk-go/v2">anthropic</a>.<a href="https://pkg.go.dev/github.com/anthropics/anthropic-sdk-go/v2#BetaGoogleManagedStorageEnabled">BetaGoogleManagedStorageEnabled</a>
- <a href="https://pkg.go.dev/github.com/anthropics/anthropic-sdk-go/v2">anthropic</a>.<a href="https://pkg.go.dev/github.com/anthropics/anthropic-sdk-go/v2#BetaGoogleManagedStorageFailedCheck">BetaGoogleManagedStorageFailedCheck</a>
- <a href="https://pkg.go.dev/github.com/anthropics/anthropic-sdk-go/v2">anthropic</a>.<a href="https://pkg.go.dev/github.com/anthropics/anthropic-sdk-go/v2#BetaGoogleManagedStorageRegionActive">BetaGoogleManagedStorageRegionActive</a>
- <a href="https://pkg.go.dev/github.com/anthropics/anthropic-sdk-go/v2">anthropic</a>.<a href="https://pkg.go.dev/github.com/anthropics/anthropic-sdk-go/v2#BetaGoogleManagedStorageRegionFailed">BetaGoogleManagedStorageRegionFailed</a>
- <a href="https://pkg.go.dev/github.com/anthropics/anthropic-sdk-go/v2">anthropic</a>.<a href="https://pkg.go.dev/github.com/anthropics/anthropic-sdk-go/v2#BetaGoogleManagedStorageRegionNotConfigured">BetaGoogleManagedStorageRegionNotConfigured</a>
- <a href="https://pkg.go.dev/github.com/anthropics/anthropic-sdk-go/v2">anthropic</a>.<a href="https://pkg.go.dev/github.com/anthropics/anthropic-sdk-go/v2#BetaGoogleManagedStorageRegionPending">BetaGoogleManagedStorageRegionPending</a>
- <a href="https://pkg.go.dev/github.com/anthropics/anthropic-sdk-go/v2">anthropic</a>.<a href="https://pkg.go.dev/github.com/anthropics/anthropic-sdk-go/v2#BetaGoogleManagedStorageRegionStatusUnion">BetaGoogleManagedStorageRegionStatusUnion</a>
- <a href="https://pkg.go.dev/github.com/anthropics/anthropic-sdk-go/v2">anthropic</a>.<a href="https://pkg.go.dev/github.com/anthropics/anthropic-sdk-go/v2#BetaGoogleManagedStorageRegionSuspended">BetaGoogleManagedStorageRegionSuspended</a>

Methods:

- <code title="get /v1/user_profiles/{user_profile_id}/providers/google/data_controls">client.Beta.UserProfiles.Providers.Google.DataControls.<a href="https://pkg.go.dev/github.com/anthropics/anthropic-sdk-go/v2#BetaUserProfileProviderGoogleDataControlService.Get">Get</a>(ctx <a href="https://pkg.go.dev/context">context</a>.<a href="https://pkg.go.dev/context#Context">Context</a>, userProfileID <a href="https://pkg.go.dev/builtin#string">string</a>, query <a href="https://pkg.go.dev/github.com/anthropics/anthropic-sdk-go/v2">anthropic</a>.<a href="https://pkg.go.dev/github.com/anthropics/anthropic-sdk-go/v2#BetaUserProfileProviderGoogleDataControlGetParams">BetaUserProfileProviderGoogleDataControlGetParams</a>) (\*<a href="https://pkg.go.dev/github.com/anthropics/anthropic-sdk-go/v2">anthropic</a>.<a href="https://pkg.go.dev/github.com/anthropics/anthropic-sdk-go/v2#BetaGoogleManagedDataControls">BetaGoogleManagedDataControls</a>, <a href="https://pkg.go.dev/builtin#error">error</a>)</code>
- <code title="post /v1/user_profiles/{user_profile_id}/providers/google/data_controls">client.Beta.UserProfiles.Providers.Google.DataControls.<a href="https://pkg.go.dev/github.com/anthropics/anthropic-sdk-go/v2#BetaUserProfileProviderGoogleDataControlService.Update">Update</a>(ctx <a href="https://pkg.go.dev/context">context</a>.<a href="https://pkg.go.dev/context#Context">Context</a>, userProfileID <a href="https://pkg.go.dev/builtin#string">string</a>, params <a href="https://pkg.go.dev/github.com/anthropics/anthropic-sdk-go/v2">anthropic</a>.<a href="https://pkg.go.dev/github.com/anthropics/anthropic-sdk-go/v2#BetaUserProfileProviderGoogleDataControlUpdateParams">BetaUserProfileProviderGoogleDataControlUpdateParams</a>) (\*<a href="https://pkg.go.dev/github.com/anthropics/anthropic-sdk-go/v2">anthropic</a>.<a href="https://pkg.go.dev/github.com/anthropics/anthropic-sdk-go/v2#BetaGoogleManagedDataControls">BetaGoogleManagedDataControls</a>, <a href="https://pkg.go.dev/builtin#error">error</a>)</code>

## Dreams

Params Types:

- <a href="https://pkg.go.dev/github.com/anthropics/anthropic-sdk-go/v2">anthropic</a>.<a href="https://pkg.go.dev/github.com/anthropics/anthropic-sdk-go/v2#BetaDreamInputUnionParam">BetaDreamInputUnionParam</a>
- <a href="https://pkg.go.dev/github.com/anthropics/anthropic-sdk-go/v2">anthropic</a>.<a href="https://pkg.go.dev/github.com/anthropics/anthropic-sdk-go/v2#BetaDreamMemoryStoreInputParam">BetaDreamMemoryStoreInputParam</a>
- <a href="https://pkg.go.dev/github.com/anthropics/anthropic-sdk-go/v2">anthropic</a>.<a href="https://pkg.go.dev/github.com/anthropics/anthropic-sdk-go/v2#BetaDreamModelConfigParam">BetaDreamModelConfigParam</a>
- <a href="https://pkg.go.dev/github.com/anthropics/anthropic-sdk-go/v2">anthropic</a>.<a href="https://pkg.go.dev/github.com/anthropics/anthropic-sdk-go/v2#BetaDreamSessionsInputParam">BetaDreamSessionsInputParam</a>
- <a href="https://pkg.go.dev/github.com/anthropics/anthropic-sdk-go/v2">anthropic</a>.<a href="https://pkg.go.dev/github.com/anthropics/anthropic-sdk-go/v2#BetaDreamStatus">BetaDreamStatus</a>
- <a href="https://pkg.go.dev/github.com/anthropics/anthropic-sdk-go/v2">anthropic</a>.<a href="https://pkg.go.dev/github.com/anthropics/anthropic-sdk-go/v2#BetaOutputBehaviorUnionParam">BetaOutputBehaviorUnionParam</a>
- <a href="https://pkg.go.dev/github.com/anthropics/anthropic-sdk-go/v2">anthropic</a>.<a href="https://pkg.go.dev/github.com/anthropics/anthropic-sdk-go/v2#BetaOutputBehaviorCreateNewParam">BetaOutputBehaviorCreateNewParam</a>
- <a href="https://pkg.go.dev/github.com/anthropics/anthropic-sdk-go/v2">anthropic</a>.<a href="https://pkg.go.dev/github.com/anthropics/anthropic-sdk-go/v2#BetaOutputBehaviorUpdateExistingParam">BetaOutputBehaviorUpdateExistingParam</a>

Response Types:

- <a href="https://pkg.go.dev/github.com/anthropics/anthropic-sdk-go/v2">anthropic</a>.<a href="https://pkg.go.dev/github.com/anthropics/anthropic-sdk-go/v2#BetaDream">BetaDream</a>
- <a href="https://pkg.go.dev/github.com/anthropics/anthropic-sdk-go/v2">anthropic</a>.<a href="https://pkg.go.dev/github.com/anthropics/anthropic-sdk-go/v2#BetaDreamErrorObject">BetaDreamErrorObject</a>
- <a href="https://pkg.go.dev/github.com/anthropics/anthropic-sdk-go/v2">anthropic</a>.<a href="https://pkg.go.dev/github.com/anthropics/anthropic-sdk-go/v2#BetaDreamInputUnion">BetaDreamInputUnion</a>
- <a href="https://pkg.go.dev/github.com/anthropics/anthropic-sdk-go/v2">anthropic</a>.<a href="https://pkg.go.dev/github.com/anthropics/anthropic-sdk-go/v2#BetaDreamMemoryStoreInput">BetaDreamMemoryStoreInput</a>
- <a href="https://pkg.go.dev/github.com/anthropics/anthropic-sdk-go/v2">anthropic</a>.<a href="https://pkg.go.dev/github.com/anthropics/anthropic-sdk-go/v2#BetaDreamModelConfig">BetaDreamModelConfig</a>
- <a href="https://pkg.go.dev/github.com/anthropics/anthropic-sdk-go/v2">anthropic</a>.<a href="https://pkg.go.dev/github.com/anthropics/anthropic-sdk-go/v2#BetaDreamOutput">BetaDreamOutput</a>
- <a href="https://pkg.go.dev/github.com/anthropics/anthropic-sdk-go/v2">anthropic</a>.<a href="https://pkg.go.dev/github.com/anthropics/anthropic-sdk-go/v2#BetaDreamSessionsInput">BetaDreamSessionsInput</a>
- <a href="https://pkg.go.dev/github.com/anthropics/anthropic-sdk-go/v2">anthropic</a>.<a href="https://pkg.go.dev/github.com/anthropics/anthropic-sdk-go/v2#BetaDreamStatus">BetaDreamStatus</a>
- <a href="https://pkg.go.dev/github.com/anthropics/anthropic-sdk-go/v2">anthropic</a>.<a href="https://pkg.go.dev/github.com/anthropics/anthropic-sdk-go/v2#BetaDreamUsage">BetaDreamUsage</a>
- <a href="https://pkg.go.dev/github.com/anthropics/anthropic-sdk-go/v2">anthropic</a>.<a href="https://pkg.go.dev/github.com/anthropics/anthropic-sdk-go/v2#BetaOutputBehaviorUnion">BetaOutputBehaviorUnion</a>
- <a href="https://pkg.go.dev/github.com/anthropics/anthropic-sdk-go/v2">anthropic</a>.<a href="https://pkg.go.dev/github.com/anthropics/anthropic-sdk-go/v2#BetaOutputBehaviorCreateNew">BetaOutputBehaviorCreateNew</a>
- <a href="https://pkg.go.dev/github.com/anthropics/anthropic-sdk-go/v2">anthropic</a>.<a href="https://pkg.go.dev/github.com/anthropics/anthropic-sdk-go/v2#BetaOutputBehaviorUpdateExisting">BetaOutputBehaviorUpdateExisting</a>

Methods:

- <code title="post /v1/dreams">client.Beta.Dreams.<a href="https://pkg.go.dev/github.com/anthropics/anthropic-sdk-go/v2#BetaDreamService.New">New</a>(ctx <a href="https://pkg.go.dev/context">context</a>.<a href="https://pkg.go.dev/context#Context">Context</a>, params <a href="https://pkg.go.dev/github.com/anthropics/anthropic-sdk-go/v2">anthropic</a>.<a href="https://pkg.go.dev/github.com/anthropics/anthropic-sdk-go/v2#BetaDreamNewParams">BetaDreamNewParams</a>) (\*<a href="https://pkg.go.dev/github.com/anthropics/anthropic-sdk-go/v2">anthropic</a>.<a href="https://pkg.go.dev/github.com/anthropics/anthropic-sdk-go/v2#BetaDream">BetaDream</a>, <a href="https://pkg.go.dev/builtin#error">error</a>)</code>
- <code title="get /v1/dreams/{dream_id}">client.Beta.Dreams.<a href="https://pkg.go.dev/github.com/anthropics/anthropic-sdk-go/v2#BetaDreamService.Get">Get</a>(ctx <a href="https://pkg.go.dev/context">context</a>.<a href="https://pkg.go.dev/context#Context">Context</a>, dreamID <a href="https://pkg.go.dev/builtin#string">string</a>, query <a href="https://pkg.go.dev/github.com/anthropics/anthropic-sdk-go/v2">anthropic</a>.<a href="https://pkg.go.dev/github.com/anthropics/anthropic-sdk-go/v2#BetaDreamGetParams">BetaDreamGetParams</a>) (\*<a href="https://pkg.go.dev/github.com/anthropics/anthropic-sdk-go/v2">anthropic</a>.<a href="https://pkg.go.dev/github.com/anthropics/anthropic-sdk-go/v2#BetaDream">BetaDream</a>, <a href="https://pkg.go.dev/builtin#error">error</a>)</code>
- <code title="get /v1/dreams">client.Beta.Dreams.<a href="https://pkg.go.dev/github.com/anthropics/anthropic-sdk-go/v2#BetaDreamService.List">List</a>(ctx <a href="https://pkg.go.dev/context">context</a>.<a href="https://pkg.go.dev/context#Context">Context</a>, params <a href="https://pkg.go.dev/github.com/anthropics/anthropic-sdk-go/v2">anthropic</a>.<a href="https://pkg.go.dev/github.com/anthropics/anthropic-sdk-go/v2#BetaDreamListParams">BetaDreamListParams</a>) (\*<a href="https://pkg.go.dev/github.com/anthropics/anthropic-sdk-go/v2/packages/pagination">pagination</a>.<a href="https://pkg.go.dev/github.com/anthropics/anthropic-sdk-go/v2/packages/pagination#PageCursor">PageCursor</a>[<a href="https://pkg.go.dev/github.com/anthropics/anthropic-sdk-go/v2">anthropic</a>.<a href="https://pkg.go.dev/github.com/anthropics/anthropic-sdk-go/v2#BetaDream">BetaDream</a>], <a href="https://pkg.go.dev/builtin#error">error</a>)</code>
- <code title="post /v1/dreams/{dream_id}/archive">client.Beta.Dreams.<a href="https://pkg.go.dev/github.com/anthropics/anthropic-sdk-go/v2#BetaDreamService.Archive">Archive</a>(ctx <a href="https://pkg.go.dev/context">context</a>.<a href="https://pkg.go.dev/context#Context">Context</a>, dreamID <a href="https://pkg.go.dev/builtin#string">string</a>, body <a href="https://pkg.go.dev/github.com/anthropics/anthropic-sdk-go/v2">anthropic</a>.<a href="https://pkg.go.dev/github.com/anthropics/anthropic-sdk-go/v2#BetaDreamArchiveParams">BetaDreamArchiveParams</a>) (\*<a href="https://pkg.go.dev/github.com/anthropics/anthropic-sdk-go/v2">anthropic</a>.<a href="https://pkg.go.dev/github.com/anthropics/anthropic-sdk-go/v2#BetaDream">BetaDream</a>, <a href="https://pkg.go.dev/builtin#error">error</a>)</code>
- <code title="post /v1/dreams/{dream_id}/cancel">client.Beta.Dreams.<a href="https://pkg.go.dev/github.com/anthropics/anthropic-sdk-go/v2#BetaDreamService.Cancel">Cancel</a>(ctx <a href="https://pkg.go.dev/context">context</a>.<a href="https://pkg.go.dev/context#Context">Context</a>, dreamID <a href="https://pkg.go.dev/builtin#string">string</a>, body <a href="https://pkg.go.dev/github.com/anthropics/anthropic-sdk-go/v2">anthropic</a>.<a href="https://pkg.go.dev/github.com/anthropics/anthropic-sdk-go/v2#BetaDreamCancelParams">BetaDreamCancelParams</a>) (\*<a href="https://pkg.go.dev/github.com/anthropics/anthropic-sdk-go/v2">anthropic</a>.<a href="https://pkg.go.dev/github.com/anthropics/anthropic-sdk-go/v2#BetaDream">BetaDream</a>, <a href="https://pkg.go.dev/builtin#error">error</a>)</code>

## Tunnels

Response Types:

- <a href="https://pkg.go.dev/github.com/anthropics/anthropic-sdk-go/v2">anthropic</a>.<a href="https://pkg.go.dev/github.com/anthropics/anthropic-sdk-go/v2#BetaTunnel">BetaTunnel</a>
- <a href="https://pkg.go.dev/github.com/anthropics/anthropic-sdk-go/v2">anthropic</a>.<a href="https://pkg.go.dev/github.com/anthropics/anthropic-sdk-go/v2#BetaTunnelToken">BetaTunnelToken</a>

Methods:

- <code title="post /v1/tunnels">client.Beta.Tunnels.<a href="https://pkg.go.dev/github.com/anthropics/anthropic-sdk-go/v2#BetaTunnelService.New">New</a>(ctx <a href="https://pkg.go.dev/context">context</a>.<a href="https://pkg.go.dev/context#Context">Context</a>, params <a href="https://pkg.go.dev/github.com/anthropics/anthropic-sdk-go/v2">anthropic</a>.<a href="https://pkg.go.dev/github.com/anthropics/anthropic-sdk-go/v2#BetaTunnelNewParams">BetaTunnelNewParams</a>) (\*<a href="https://pkg.go.dev/github.com/anthropics/anthropic-sdk-go/v2">anthropic</a>.<a href="https://pkg.go.dev/github.com/anthropics/anthropic-sdk-go/v2#BetaTunnel">BetaTunnel</a>, <a href="https://pkg.go.dev/builtin#error">error</a>)</code>
- <code title="get /v1/tunnels/{tunnel_id}">client.Beta.Tunnels.<a href="https://pkg.go.dev/github.com/anthropics/anthropic-sdk-go/v2#BetaTunnelService.Get">Get</a>(ctx <a href="https://pkg.go.dev/context">context</a>.<a href="https://pkg.go.dev/context#Context">Context</a>, tunnelID <a href="https://pkg.go.dev/builtin#string">string</a>, query <a href="https://pkg.go.dev/github.com/anthropics/anthropic-sdk-go/v2">anthropic</a>.<a href="https://pkg.go.dev/github.com/anthropics/anthropic-sdk-go/v2#BetaTunnelGetParams">BetaTunnelGetParams</a>) (\*<a href="https://pkg.go.dev/github.com/anthropics/anthropic-sdk-go/v2">anthropic</a>.<a href="https://pkg.go.dev/github.com/anthropics/anthropic-sdk-go/v2#BetaTunnel">BetaTunnel</a>, <a href="https://pkg.go.dev/builtin#error">error</a>)</code>
- <code title="get /v1/tunnels">client.Beta.Tunnels.<a href="https://pkg.go.dev/github.com/anthropics/anthropic-sdk-go/v2#BetaTunnelService.List">List</a>(ctx <a href="https://pkg.go.dev/context">context</a>.<a href="https://pkg.go.dev/context#Context">Context</a>, params <a href="https://pkg.go.dev/github.com/anthropics/anthropic-sdk-go/v2">anthropic</a>.<a href="https://pkg.go.dev/github.com/anthropics/anthropic-sdk-go/v2#BetaTunnelListParams">BetaTunnelListParams</a>) (\*<a href="https://pkg.go.dev/github.com/anthropics/anthropic-sdk-go/v2/packages/pagination">pagination</a>.<a href="https://pkg.go.dev/github.com/anthropics/anthropic-sdk-go/v2/packages/pagination#PageCursor">PageCursor</a>[<a href="https://pkg.go.dev/github.com/anthropics/anthropic-sdk-go/v2">anthropic</a>.<a href="https://pkg.go.dev/github.com/anthropics/anthropic-sdk-go/v2#BetaTunnel">BetaTunnel</a>], <a href="https://pkg.go.dev/builtin#error">error</a>)</code>
- <code title="post /v1/tunnels/{tunnel_id}/archive">client.Beta.Tunnels.<a href="https://pkg.go.dev/github.com/anthropics/anthropic-sdk-go/v2#BetaTunnelService.Archive">Archive</a>(ctx <a href="https://pkg.go.dev/context">context</a>.<a href="https://pkg.go.dev/context#Context">Context</a>, tunnelID <a href="https://pkg.go.dev/builtin#string">string</a>, body <a href="https://pkg.go.dev/github.com/anthropics/anthropic-sdk-go/v2">anthropic</a>.<a href="https://pkg.go.dev/github.com/anthropics/anthropic-sdk-go/v2#BetaTunnelArchiveParams">BetaTunnelArchiveParams</a>) (\*<a href="https://pkg.go.dev/github.com/anthropics/anthropic-sdk-go/v2">anthropic</a>.<a href="https://pkg.go.dev/github.com/anthropics/anthropic-sdk-go/v2#BetaTunnel">BetaTunnel</a>, <a href="https://pkg.go.dev/builtin#error">error</a>)</code>
- <code title="post /v1/tunnels/{tunnel_id}/reveal_token">client.Beta.Tunnels.<a href="https://pkg.go.dev/github.com/anthropics/anthropic-sdk-go/v2#BetaTunnelService.RevealToken">RevealToken</a>(ctx <a href="https://pkg.go.dev/context">context</a>.<a href="https://pkg.go.dev/context#Context">Context</a>, tunnelID <a href="https://pkg.go.dev/builtin#string">string</a>, body <a href="https://pkg.go.dev/github.com/anthropics/anthropic-sdk-go/v2">anthropic</a>.<a href="https://pkg.go.dev/github.com/anthropics/anthropic-sdk-go/v2#BetaTunnelRevealTokenParams">BetaTunnelRevealTokenParams</a>) (\*<a href="https://pkg.go.dev/github.com/anthropics/anthropic-sdk-go/v2">anthropic</a>.<a href="https://pkg.go.dev/github.com/anthropics/anthropic-sdk-go/v2#BetaTunnelToken">BetaTunnelToken</a>, <a href="https://pkg.go.dev/builtin#error">error</a>)</code>
- <code title="post /v1/tunnels/{tunnel_id}/rotate_token">client.Beta.Tunnels.<a href="https://pkg.go.dev/github.com/anthropics/anthropic-sdk-go/v2#BetaTunnelService.RotateToken">RotateToken</a>(ctx <a href="https://pkg.go.dev/context">context</a>.<a href="https://pkg.go.dev/context#Context">Context</a>, tunnelID <a href="https://pkg.go.dev/builtin#string">string</a>, params <a href="https://pkg.go.dev/github.com/anthropics/anthropic-sdk-go/v2">anthropic</a>.<a href="https://pkg.go.dev/github.com/anthropics/anthropic-sdk-go/v2#BetaTunnelRotateTokenParams">BetaTunnelRotateTokenParams</a>) (\*<a href="https://pkg.go.dev/github.com/anthropics/anthropic-sdk-go/v2">anthropic</a>.<a href="https://pkg.go.dev/github.com/anthropics/anthropic-sdk-go/v2#BetaTunnelToken">BetaTunnelToken</a>, <a href="https://pkg.go.dev/builtin#error">error</a>)</code>

### Certificates

Response Types:

- <a href="https://pkg.go.dev/github.com/anthropics/anthropic-sdk-go/v2">anthropic</a>.<a href="https://pkg.go.dev/github.com/anthropics/anthropic-sdk-go/v2#BetaTunnelCertificate">BetaTunnelCertificate</a>

Methods:

- <code title="post /v1/tunnels/{tunnel_id}/certificates">client.Beta.Tunnels.Certificates.<a href="https://pkg.go.dev/github.com/anthropics/anthropic-sdk-go/v2#BetaTunnelCertificateService.New">New</a>(ctx <a href="https://pkg.go.dev/context">context</a>.<a href="https://pkg.go.dev/context#Context">Context</a>, tunnelID <a href="https://pkg.go.dev/builtin#string">string</a>, params <a href="https://pkg.go.dev/github.com/anthropics/anthropic-sdk-go/v2">anthropic</a>.<a href="https://pkg.go.dev/github.com/anthropics/anthropic-sdk-go/v2#BetaTunnelCertificateNewParams">BetaTunnelCertificateNewParams</a>) (\*<a href="https://pkg.go.dev/github.com/anthropics/anthropic-sdk-go/v2">anthropic</a>.<a href="https://pkg.go.dev/github.com/anthropics/anthropic-sdk-go/v2#BetaTunnelCertificate">BetaTunnelCertificate</a>, <a href="https://pkg.go.dev/builtin#error">error</a>)</code>
- <code title="get /v1/tunnels/{tunnel_id}/certificates/{certificate_id}">client.Beta.Tunnels.Certificates.<a href="https://pkg.go.dev/github.com/anthropics/anthropic-sdk-go/v2#BetaTunnelCertificateService.Get">Get</a>(ctx <a href="https://pkg.go.dev/context">context</a>.<a href="https://pkg.go.dev/context#Context">Context</a>, certificateID <a href="https://pkg.go.dev/builtin#string">string</a>, params <a href="https://pkg.go.dev/github.com/anthropics/anthropic-sdk-go/v2">anthropic</a>.<a href="https://pkg.go.dev/github.com/anthropics/anthropic-sdk-go/v2#BetaTunnelCertificateGetParams">BetaTunnelCertificateGetParams</a>) (\*<a href="https://pkg.go.dev/github.com/anthropics/anthropic-sdk-go/v2">anthropic</a>.<a href="https://pkg.go.dev/github.com/anthropics/anthropic-sdk-go/v2#BetaTunnelCertificate">BetaTunnelCertificate</a>, <a href="https://pkg.go.dev/builtin#error">error</a>)</code>
- <code title="get /v1/tunnels/{tunnel_id}/certificates">client.Beta.Tunnels.Certificates.<a href="https://pkg.go.dev/github.com/anthropics/anthropic-sdk-go/v2#BetaTunnelCertificateService.List">List</a>(ctx <a href="https://pkg.go.dev/context">context</a>.<a href="https://pkg.go.dev/context#Context">Context</a>, tunnelID <a href="https://pkg.go.dev/builtin#string">string</a>, params <a href="https://pkg.go.dev/github.com/anthropics/anthropic-sdk-go/v2">anthropic</a>.<a href="https://pkg.go.dev/github.com/anthropics/anthropic-sdk-go/v2#BetaTunnelCertificateListParams">BetaTunnelCertificateListParams</a>) (\*<a href="https://pkg.go.dev/github.com/anthropics/anthropic-sdk-go/v2/packages/pagination">pagination</a>.<a href="https://pkg.go.dev/github.com/anthropics/anthropic-sdk-go/v2/packages/pagination#PageCursor">PageCursor</a>[<a href="https://pkg.go.dev/github.com/anthropics/anthropic-sdk-go/v2">anthropic</a>.<a href="https://pkg.go.dev/github.com/anthropics/anthropic-sdk-go/v2#BetaTunnelCertificate">BetaTunnelCertificate</a>], <a href="https://pkg.go.dev/builtin#error">error</a>)</code>
- <code title="post /v1/tunnels/{tunnel_id}/certificates/{certificate_id}/archive">client.Beta.Tunnels.Certificates.<a href="https://pkg.go.dev/github.com/anthropics/anthropic-sdk-go/v2#BetaTunnelCertificateService.Archive">Archive</a>(ctx <a href="https://pkg.go.dev/context">context</a>.<a href="https://pkg.go.dev/context#Context">Context</a>, certificateID <a href="https://pkg.go.dev/builtin#string">string</a>, params <a href="https://pkg.go.dev/github.com/anthropics/anthropic-sdk-go/v2">anthropic</a>.<a href="https://pkg.go.dev/github.com/anthropics/anthropic-sdk-go/v2#BetaTunnelCertificateArchiveParams">BetaTunnelCertificateArchiveParams</a>) (\*<a href="https://pkg.go.dev/github.com/anthropics/anthropic-sdk-go/v2">anthropic</a>.<a href="https://pkg.go.dev/github.com/anthropics/anthropic-sdk-go/v2#BetaTunnelCertificate">BetaTunnelCertificate</a>, <a href="https://pkg.go.dev/builtin#error">error</a>)</code>

## Compliance

### Review

Params Types:

- <a href="https://pkg.go.dev/github.com/anthropics/anthropic-sdk-go/v2">anthropic</a>.<a href="https://pkg.go.dev/github.com/anthropics/anthropic-sdk-go/v2#BetaComplianceReviewOrder">BetaComplianceReviewOrder</a>

#### Cases

Params Types:

- <a href="https://pkg.go.dev/github.com/anthropics/anthropic-sdk-go/v2">anthropic</a>.<a href="https://pkg.go.dev/github.com/anthropics/anthropic-sdk-go/v2#BetaComplianceReviewCaseOrderBy">BetaComplianceReviewCaseOrderBy</a>
- <a href="https://pkg.go.dev/github.com/anthropics/anthropic-sdk-go/v2">anthropic</a>.<a href="https://pkg.go.dev/github.com/anthropics/anthropic-sdk-go/v2#BetaComplianceReviewCaseStatusFilter">BetaComplianceReviewCaseStatusFilter</a>
- <a href="https://pkg.go.dev/github.com/anthropics/anthropic-sdk-go/v2">anthropic</a>.<a href="https://pkg.go.dev/github.com/anthropics/anthropic-sdk-go/v2#BetaComplianceReviewDetermination">BetaComplianceReviewDetermination</a>
- <a href="https://pkg.go.dev/github.com/anthropics/anthropic-sdk-go/v2">anthropic</a>.<a href="https://pkg.go.dev/github.com/anthropics/anthropic-sdk-go/v2#BetaComplianceReviewVerdictParam">BetaComplianceReviewVerdictParam</a>
- <a href="https://pkg.go.dev/github.com/anthropics/anthropic-sdk-go/v2">anthropic</a>.<a href="https://pkg.go.dev/github.com/anthropics/anthropic-sdk-go/v2#BetaComplianceReviewViolatedPolicyCategory">BetaComplianceReviewViolatedPolicyCategory</a>

Response Types:

- <a href="https://pkg.go.dev/github.com/anthropics/anthropic-sdk-go/v2">anthropic</a>.<a href="https://pkg.go.dev/github.com/anthropics/anthropic-sdk-go/v2#BetaComplianceReviewCase">BetaComplianceReviewCase</a>
- <a href="https://pkg.go.dev/github.com/anthropics/anthropic-sdk-go/v2">anthropic</a>.<a href="https://pkg.go.dev/github.com/anthropics/anthropic-sdk-go/v2#BetaComplianceReviewCaseCloseReason">BetaComplianceReviewCaseCloseReason</a>
- <a href="https://pkg.go.dev/github.com/anthropics/anthropic-sdk-go/v2">anthropic</a>.<a href="https://pkg.go.dev/github.com/anthropics/anthropic-sdk-go/v2#BetaComplianceReviewCaseClosed">BetaComplianceReviewCaseClosed</a>
- <a href="https://pkg.go.dev/github.com/anthropics/anthropic-sdk-go/v2">anthropic</a>.<a href="https://pkg.go.dev/github.com/anthropics/anthropic-sdk-go/v2#BetaComplianceReviewCaseOpen">BetaComplianceReviewCaseOpen</a>
- <a href="https://pkg.go.dev/github.com/anthropics/anthropic-sdk-go/v2">anthropic</a>.<a href="https://pkg.go.dev/github.com/anthropics/anthropic-sdk-go/v2#BetaComplianceReviewCaseStatusUnion">BetaComplianceReviewCaseStatusUnion</a>
- <a href="https://pkg.go.dev/github.com/anthropics/anthropic-sdk-go/v2">anthropic</a>.<a href="https://pkg.go.dev/github.com/anthropics/anthropic-sdk-go/v2#BetaComplianceReviewEnforcementActionUnion">BetaComplianceReviewEnforcementActionUnion</a>
- <a href="https://pkg.go.dev/github.com/anthropics/anthropic-sdk-go/v2">anthropic</a>.<a href="https://pkg.go.dev/github.com/anthropics/anthropic-sdk-go/v2#BetaComplianceReviewPolicyCategory">BetaComplianceReviewPolicyCategory</a>
- <a href="https://pkg.go.dev/github.com/anthropics/anthropic-sdk-go/v2">anthropic</a>.<a href="https://pkg.go.dev/github.com/anthropics/anthropic-sdk-go/v2#BetaComplianceReviewRefusalAction">BetaComplianceReviewRefusalAction</a>
- <a href="https://pkg.go.dev/github.com/anthropics/anthropic-sdk-go/v2">anthropic</a>.<a href="https://pkg.go.dev/github.com/anthropics/anthropic-sdk-go/v2#BetaComplianceReviewTranscript">BetaComplianceReviewTranscript</a>

Methods:

- <code title="get /v1/compliance/review/cases/{case_id}">client.Beta.Compliance.Review.Cases.<a href="https://pkg.go.dev/github.com/anthropics/anthropic-sdk-go/v2#BetaComplianceReviewCaseService.Get">Get</a>(ctx <a href="https://pkg.go.dev/context">context</a>.<a href="https://pkg.go.dev/context#Context">Context</a>, caseID <a href="https://pkg.go.dev/builtin#string">string</a>, query <a href="https://pkg.go.dev/github.com/anthropics/anthropic-sdk-go/v2">anthropic</a>.<a href="https://pkg.go.dev/github.com/anthropics/anthropic-sdk-go/v2#BetaComplianceReviewCaseGetParams">BetaComplianceReviewCaseGetParams</a>) (\*<a href="https://pkg.go.dev/github.com/anthropics/anthropic-sdk-go/v2">anthropic</a>.<a href="https://pkg.go.dev/github.com/anthropics/anthropic-sdk-go/v2#BetaComplianceReviewCase">BetaComplianceReviewCase</a>, <a href="https://pkg.go.dev/builtin#error">error</a>)</code>
- <code title="get /v1/compliance/review/cases">client.Beta.Compliance.Review.Cases.<a href="https://pkg.go.dev/github.com/anthropics/anthropic-sdk-go/v2#BetaComplianceReviewCaseService.List">List</a>(ctx <a href="https://pkg.go.dev/context">context</a>.<a href="https://pkg.go.dev/context#Context">Context</a>, params <a href="https://pkg.go.dev/github.com/anthropics/anthropic-sdk-go/v2">anthropic</a>.<a href="https://pkg.go.dev/github.com/anthropics/anthropic-sdk-go/v2#BetaComplianceReviewCaseListParams">BetaComplianceReviewCaseListParams</a>) (\*<a href="https://pkg.go.dev/github.com/anthropics/anthropic-sdk-go/v2/packages/pagination">pagination</a>.<a href="https://pkg.go.dev/github.com/anthropics/anthropic-sdk-go/v2/packages/pagination#PageCursor">PageCursor</a>[<a href="https://pkg.go.dev/github.com/anthropics/anthropic-sdk-go/v2">anthropic</a>.<a href="https://pkg.go.dev/github.com/anthropics/anthropic-sdk-go/v2#BetaComplianceReviewCase">BetaComplianceReviewCase</a>], <a href="https://pkg.go.dev/builtin#error">error</a>)</code>
- <code title="post /v1/compliance/review/cases/{case_id}/respond">client.Beta.Compliance.Review.Cases.<a href="https://pkg.go.dev/github.com/anthropics/anthropic-sdk-go/v2#BetaComplianceReviewCaseService.Respond">Respond</a>(ctx <a href="https://pkg.go.dev/context">context</a>.<a href="https://pkg.go.dev/context#Context">Context</a>, caseID <a href="https://pkg.go.dev/builtin#string">string</a>, params <a href="https://pkg.go.dev/github.com/anthropics/anthropic-sdk-go/v2">anthropic</a>.<a href="https://pkg.go.dev/github.com/anthropics/anthropic-sdk-go/v2#BetaComplianceReviewCaseRespondParams">BetaComplianceReviewCaseRespondParams</a>) (\*<a href="https://pkg.go.dev/github.com/anthropics/anthropic-sdk-go/v2">anthropic</a>.<a href="https://pkg.go.dev/github.com/anthropics/anthropic-sdk-go/v2#BetaComplianceReviewCase">BetaComplianceReviewCase</a>, <a href="https://pkg.go.dev/builtin#error">error</a>)</code>

#### Notices

Response Types:

- <a href="https://pkg.go.dev/github.com/anthropics/anthropic-sdk-go/v2">anthropic</a>.<a href="https://pkg.go.dev/github.com/anthropics/anthropic-sdk-go/v2#BetaComplianceReviewNotice">BetaComplianceReviewNotice</a>
- <a href="https://pkg.go.dev/github.com/anthropics/anthropic-sdk-go/v2">anthropic</a>.<a href="https://pkg.go.dev/github.com/anthropics/anthropic-sdk-go/v2#BetaComplianceReviewNoticeKind">BetaComplianceReviewNoticeKind</a>

Methods:

- <code title="get /v1/compliance/review/notices">client.Beta.Compliance.Review.Notices.<a href="https://pkg.go.dev/github.com/anthropics/anthropic-sdk-go/v2#BetaComplianceReviewNoticeService.List">List</a>(ctx <a href="https://pkg.go.dev/context">context</a>.<a href="https://pkg.go.dev/context#Context">Context</a>, params <a href="https://pkg.go.dev/github.com/anthropics/anthropic-sdk-go/v2">anthropic</a>.<a href="https://pkg.go.dev/github.com/anthropics/anthropic-sdk-go/v2#BetaComplianceReviewNoticeListParams">BetaComplianceReviewNoticeListParams</a>) (\*<a href="https://pkg.go.dev/github.com/anthropics/anthropic-sdk-go/v2/packages/pagination">pagination</a>.<a href="https://pkg.go.dev/github.com/anthropics/anthropic-sdk-go/v2/packages/pagination#PageCursor">PageCursor</a>[<a href="https://pkg.go.dev/github.com/anthropics/anthropic-sdk-go/v2">anthropic</a>.<a href="https://pkg.go.dev/github.com/anthropics/anthropic-sdk-go/v2#BetaComplianceReviewNotice">BetaComplianceReviewNotice</a>], <a href="https://pkg.go.dev/builtin#error">error</a>)</code>

#### Items

Response Types:

- <a href="https://pkg.go.dev/github.com/anthropics/anthropic-sdk-go/v2">anthropic</a>.<a href="https://pkg.go.dev/github.com/anthropics/anthropic-sdk-go/v2#BetaComplianceReviewActorUnion">BetaComplianceReviewActorUnion</a>
- <a href="https://pkg.go.dev/github.com/anthropics/anthropic-sdk-go/v2">anthropic</a>.<a href="https://pkg.go.dev/github.com/anthropics/anthropic-sdk-go/v2#BetaComplianceReviewAPIActor">BetaComplianceReviewAPIActor</a>
- <a href="https://pkg.go.dev/github.com/anthropics/anthropic-sdk-go/v2">anthropic</a>.<a href="https://pkg.go.dev/github.com/anthropics/anthropic-sdk-go/v2#BetaComplianceReviewContentNotCaptured">BetaComplianceReviewContentNotCaptured</a>
- <a href="https://pkg.go.dev/github.com/anthropics/anthropic-sdk-go/v2">anthropic</a>.<a href="https://pkg.go.dev/github.com/anthropics/anthropic-sdk-go/v2#BetaComplianceReviewContentUnavailableReasonUnion">BetaComplianceReviewContentUnavailableReasonUnion</a>
- <a href="https://pkg.go.dev/github.com/anthropics/anthropic-sdk-go/v2">anthropic</a>.<a href="https://pkg.go.dev/github.com/anthropics/anthropic-sdk-go/v2#BetaComplianceReviewCreateMessageContent">BetaComplianceReviewCreateMessageContent</a>
- <a href="https://pkg.go.dev/github.com/anthropics/anthropic-sdk-go/v2">anthropic</a>.<a href="https://pkg.go.dev/github.com/anthropics/anthropic-sdk-go/v2#BetaComplianceReviewItem">BetaComplianceReviewItem</a>
- <a href="https://pkg.go.dev/github.com/anthropics/anthropic-sdk-go/v2">anthropic</a>.<a href="https://pkg.go.dev/github.com/anthropics/anthropic-sdk-go/v2#BetaComplianceReviewItemDetailsUnion">BetaComplianceReviewItemDetailsUnion</a>
- <a href="https://pkg.go.dev/github.com/anthropics/anthropic-sdk-go/v2">anthropic</a>.<a href="https://pkg.go.dev/github.com/anthropics/anthropic-sdk-go/v2#BetaComplianceReviewMessageContentUnion">BetaComplianceReviewMessageContentUnion</a>
- <a href="https://pkg.go.dev/github.com/anthropics/anthropic-sdk-go/v2">anthropic</a>.<a href="https://pkg.go.dev/github.com/anthropics/anthropic-sdk-go/v2#BetaComplianceReviewMessageDetails">BetaComplianceReviewMessageDetails</a>
- <a href="https://pkg.go.dev/github.com/anthropics/anthropic-sdk-go/v2">anthropic</a>.<a href="https://pkg.go.dev/github.com/anthropics/anthropic-sdk-go/v2#BetaComplianceReviewReadReasonUnion">BetaComplianceReviewReadReasonUnion</a>
- <a href="https://pkg.go.dev/github.com/anthropics/anthropic-sdk-go/v2">anthropic</a>.<a href="https://pkg.go.dev/github.com/anthropics/anthropic-sdk-go/v2#BetaComplianceReviewSafeguardsReason">BetaComplianceReviewSafeguardsReason</a>
- <a href="https://pkg.go.dev/github.com/anthropics/anthropic-sdk-go/v2">anthropic</a>.<a href="https://pkg.go.dev/github.com/anthropics/anthropic-sdk-go/v2#BetaComplianceReviewServiceAccountActor">BetaComplianceReviewServiceAccountActor</a>
- <a href="https://pkg.go.dev/github.com/anthropics/anthropic-sdk-go/v2">anthropic</a>.<a href="https://pkg.go.dev/github.com/anthropics/anthropic-sdk-go/v2#BetaComplianceReviewStoredCopyUnavailable">BetaComplianceReviewStoredCopyUnavailable</a>
- <a href="https://pkg.go.dev/github.com/anthropics/anthropic-sdk-go/v2">anthropic</a>.<a href="https://pkg.go.dev/github.com/anthropics/anthropic-sdk-go/v2#BetaComplianceReviewUserActor">BetaComplianceReviewUserActor</a>

Methods:

- <code title="get /v1/compliance/review/items/{item_id}">client.Beta.Compliance.Review.Items.<a href="https://pkg.go.dev/github.com/anthropics/anthropic-sdk-go/v2#BetaComplianceReviewItemService.Get">Get</a>(ctx <a href="https://pkg.go.dev/context">context</a>.<a href="https://pkg.go.dev/context#Context">Context</a>, itemID <a href="https://pkg.go.dev/builtin#string">string</a>, query <a href="https://pkg.go.dev/github.com/anthropics/anthropic-sdk-go/v2">anthropic</a>.<a href="https://pkg.go.dev/github.com/anthropics/anthropic-sdk-go/v2#BetaComplianceReviewItemGetParams">BetaComplianceReviewItemGetParams</a>) (\*<a href="https://pkg.go.dev/github.com/anthropics/anthropic-sdk-go/v2">anthropic</a>.<a href="https://pkg.go.dev/github.com/anthropics/anthropic-sdk-go/v2#BetaComplianceReviewItem">BetaComplianceReviewItem</a>, <a href="https://pkg.go.dev/builtin#error">error</a>)</code>

## Organization

Response Types:

- <a href="https://pkg.go.dev/github.com/anthropics/anthropic-sdk-go/v2">anthropic</a>.<a href="https://pkg.go.dev/github.com/anthropics/anthropic-sdk-go/v2#BetaApprovalRequiredErrorDetails">BetaApprovalRequiredErrorDetails</a>
- <a href="https://pkg.go.dev/github.com/anthropics/anthropic-sdk-go/v2">anthropic</a>.<a href="https://pkg.go.dev/github.com/anthropics/anthropic-sdk-go/v2#BetaAuthorizationCheckUnavailableErrorDetails">BetaAuthorizationCheckUnavailableErrorDetails</a>
- <a href="https://pkg.go.dev/github.com/anthropics/anthropic-sdk-go/v2">anthropic</a>.<a href="https://pkg.go.dev/github.com/anthropics/anthropic-sdk-go/v2#BetaHumanReviewNotAvailableErrorDetails">BetaHumanReviewNotAvailableErrorDetails</a>
- <a href="https://pkg.go.dev/github.com/anthropics/anthropic-sdk-go/v2">anthropic</a>.<a href="https://pkg.go.dev/github.com/anthropics/anthropic-sdk-go/v2#BetaInvalidTagValueErrorDetails">BetaInvalidTagValueErrorDetails</a>
- <a href="https://pkg.go.dev/github.com/anthropics/anthropic-sdk-go/v2">anthropic</a>.<a href="https://pkg.go.dev/github.com/anthropics/anthropic-sdk-go/v2#BetaLegalAttestationRequiredErrorDetails">BetaLegalAttestationRequiredErrorDetails</a>
- <a href="https://pkg.go.dev/github.com/anthropics/anthropic-sdk-go/v2">anthropic</a>.<a href="https://pkg.go.dev/github.com/anthropics/anthropic-sdk-go/v2#BetaOrganization">BetaOrganization</a>
- <a href="https://pkg.go.dev/github.com/anthropics/anthropic-sdk-go/v2">anthropic</a>.<a href="https://pkg.go.dev/github.com/anthropics/anthropic-sdk-go/v2#BetaOrganizationNotEligibleErrorDetails">BetaOrganizationNotEligibleErrorDetails</a>
- <a href="https://pkg.go.dev/github.com/anthropics/anthropic-sdk-go/v2">anthropic</a>.<a href="https://pkg.go.dev/github.com/anthropics/anthropic-sdk-go/v2#BetaOrganizationRole">BetaOrganizationRole</a>
- <a href="https://pkg.go.dev/github.com/anthropics/anthropic-sdk-go/v2">anthropic</a>.<a href="https://pkg.go.dev/github.com/anthropics/anthropic-sdk-go/v2#BetaReportPageTooLargeErrorDetails">BetaReportPageTooLargeErrorDetails</a>
- <a href="https://pkg.go.dev/github.com/anthropics/anthropic-sdk-go/v2">anthropic</a>.<a href="https://pkg.go.dev/github.com/anthropics/anthropic-sdk-go/v2#BetaTooManyReportGroupsErrorDetails">BetaTooManyReportGroupsErrorDetails</a>

Methods:

- <code title="get /v1/organizations/me">client.Beta.Organization.<a href="https://pkg.go.dev/github.com/anthropics/anthropic-sdk-go/v2#BetaOrganizationService.Get">Get</a>(ctx <a href="https://pkg.go.dev/context">context</a>.<a href="https://pkg.go.dev/context#Context">Context</a>) (\*<a href="https://pkg.go.dev/github.com/anthropics/anthropic-sdk-go/v2">anthropic</a>.<a href="https://pkg.go.dev/github.com/anthropics/anthropic-sdk-go/v2#BetaOrganization">BetaOrganization</a>, <a href="https://pkg.go.dev/builtin#error">error</a>)</code>

### APIKeys

Params Types:

- <a href="https://pkg.go.dev/github.com/anthropics/anthropic-sdk-go/v2">anthropic</a>.<a href="https://pkg.go.dev/github.com/anthropics/anthropic-sdk-go/v2#BetaAPIKeyType">BetaAPIKeyType</a>

Response Types:

- <a href="https://pkg.go.dev/github.com/anthropics/anthropic-sdk-go/v2">anthropic</a>.<a href="https://pkg.go.dev/github.com/anthropics/anthropic-sdk-go/v2#BetaAPIKey">BetaAPIKey</a>
- <a href="https://pkg.go.dev/github.com/anthropics/anthropic-sdk-go/v2">anthropic</a>.<a href="https://pkg.go.dev/github.com/anthropics/anthropic-sdk-go/v2#BetaAPIKeyCreatedBy">BetaAPIKeyCreatedBy</a>
- <a href="https://pkg.go.dev/github.com/anthropics/anthropic-sdk-go/v2">anthropic</a>.<a href="https://pkg.go.dev/github.com/anthropics/anthropic-sdk-go/v2#BetaAPIKeyOrganizationScope">BetaAPIKeyOrganizationScope</a>
- <a href="https://pkg.go.dev/github.com/anthropics/anthropic-sdk-go/v2">anthropic</a>.<a href="https://pkg.go.dev/github.com/anthropics/anthropic-sdk-go/v2#BetaAPIKeyServiceAccountActor">BetaAPIKeyServiceAccountActor</a>
- <a href="https://pkg.go.dev/github.com/anthropics/anthropic-sdk-go/v2">anthropic</a>.<a href="https://pkg.go.dev/github.com/anthropics/anthropic-sdk-go/v2#BetaAPIKeyType">BetaAPIKeyType</a>
- <a href="https://pkg.go.dev/github.com/anthropics/anthropic-sdk-go/v2">anthropic</a>.<a href="https://pkg.go.dev/github.com/anthropics/anthropic-sdk-go/v2#BetaAPIKeyUserActor">BetaAPIKeyUserActor</a>
- <a href="https://pkg.go.dev/github.com/anthropics/anthropic-sdk-go/v2">anthropic</a>.<a href="https://pkg.go.dev/github.com/anthropics/anthropic-sdk-go/v2#BetaAPIKeyWorkspaceScope">BetaAPIKeyWorkspaceScope</a>

Methods:

- <code title="get /v1/organizations/api_keys/{api_key_id}">client.Beta.Organization.APIKeys.<a href="https://pkg.go.dev/github.com/anthropics/anthropic-sdk-go/v2#BetaOrganizationAPIKeyService.Get">Get</a>(ctx <a href="https://pkg.go.dev/context">context</a>.<a href="https://pkg.go.dev/context#Context">Context</a>, apiKeyID <a href="https://pkg.go.dev/builtin#string">string</a>) (\*<a href="https://pkg.go.dev/github.com/anthropics/anthropic-sdk-go/v2">anthropic</a>.<a href="https://pkg.go.dev/github.com/anthropics/anthropic-sdk-go/v2#BetaAPIKey">BetaAPIKey</a>, <a href="https://pkg.go.dev/builtin#error">error</a>)</code>
- <code title="post /v1/organizations/api_keys/{api_key_id}">client.Beta.Organization.APIKeys.<a href="https://pkg.go.dev/github.com/anthropics/anthropic-sdk-go/v2#BetaOrganizationAPIKeyService.Update">Update</a>(ctx <a href="https://pkg.go.dev/context">context</a>.<a href="https://pkg.go.dev/context#Context">Context</a>, apiKeyID <a href="https://pkg.go.dev/builtin#string">string</a>, body <a href="https://pkg.go.dev/github.com/anthropics/anthropic-sdk-go/v2">anthropic</a>.<a href="https://pkg.go.dev/github.com/anthropics/anthropic-sdk-go/v2#BetaOrganizationAPIKeyUpdateParams">BetaOrganizationAPIKeyUpdateParams</a>) (\*<a href="https://pkg.go.dev/github.com/anthropics/anthropic-sdk-go/v2">anthropic</a>.<a href="https://pkg.go.dev/github.com/anthropics/anthropic-sdk-go/v2#BetaAPIKey">BetaAPIKey</a>, <a href="https://pkg.go.dev/builtin#error">error</a>)</code>
- <code title="get /v1/organizations/api_keys">client.Beta.Organization.APIKeys.<a href="https://pkg.go.dev/github.com/anthropics/anthropic-sdk-go/v2#BetaOrganizationAPIKeyService.List">List</a>(ctx <a href="https://pkg.go.dev/context">context</a>.<a href="https://pkg.go.dev/context#Context">Context</a>, query <a href="https://pkg.go.dev/github.com/anthropics/anthropic-sdk-go/v2">anthropic</a>.<a href="https://pkg.go.dev/github.com/anthropics/anthropic-sdk-go/v2#BetaOrganizationAPIKeyListParams">BetaOrganizationAPIKeyListParams</a>) (\*<a href="https://pkg.go.dev/github.com/anthropics/anthropic-sdk-go/v2/packages/pagination">pagination</a>.<a href="https://pkg.go.dev/github.com/anthropics/anthropic-sdk-go/v2/packages/pagination#Page">Page</a>[<a href="https://pkg.go.dev/github.com/anthropics/anthropic-sdk-go/v2">anthropic</a>.<a href="https://pkg.go.dev/github.com/anthropics/anthropic-sdk-go/v2#BetaAPIKey">BetaAPIKey</a>], <a href="https://pkg.go.dev/builtin#error">error</a>)</code>

### ExternalKeys

Params Types:

- <a href="https://pkg.go.dev/github.com/anthropics/anthropic-sdk-go/v2">anthropic</a>.<a href="https://pkg.go.dev/github.com/anthropics/anthropic-sdk-go/v2#BetaAWSExternalKeyConfigParam">BetaAWSExternalKeyConfigParam</a>
- <a href="https://pkg.go.dev/github.com/anthropics/anthropic-sdk-go/v2">anthropic</a>.<a href="https://pkg.go.dev/github.com/anthropics/anthropic-sdk-go/v2#BetaAzureExternalKeyConfigParam">BetaAzureExternalKeyConfigParam</a>
- <a href="https://pkg.go.dev/github.com/anthropics/anthropic-sdk-go/v2">anthropic</a>.<a href="https://pkg.go.dev/github.com/anthropics/anthropic-sdk-go/v2#BetaGCPExternalKeyConfigParam">BetaGCPExternalKeyConfigParam</a>

Response Types:

- <a href="https://pkg.go.dev/github.com/anthropics/anthropic-sdk-go/v2">anthropic</a>.<a href="https://pkg.go.dev/github.com/anthropics/anthropic-sdk-go/v2#BetaAWSExternalKeyConfig">BetaAWSExternalKeyConfig</a>
- <a href="https://pkg.go.dev/github.com/anthropics/anthropic-sdk-go/v2">anthropic</a>.<a href="https://pkg.go.dev/github.com/anthropics/anthropic-sdk-go/v2#BetaAzureExternalKeyConfig">BetaAzureExternalKeyConfig</a>
- <a href="https://pkg.go.dev/github.com/anthropics/anthropic-sdk-go/v2">anthropic</a>.<a href="https://pkg.go.dev/github.com/anthropics/anthropic-sdk-go/v2#BetaExternalKey">BetaExternalKey</a>
- <a href="https://pkg.go.dev/github.com/anthropics/anthropic-sdk-go/v2">anthropic</a>.<a href="https://pkg.go.dev/github.com/anthropics/anthropic-sdk-go/v2#BetaExternalKeyAttachedAttachment">BetaExternalKeyAttachedAttachment</a>
- <a href="https://pkg.go.dev/github.com/anthropics/anthropic-sdk-go/v2">anthropic</a>.<a href="https://pkg.go.dev/github.com/anthropics/anthropic-sdk-go/v2#BetaExternalKeyUnattachedAttachment">BetaExternalKeyUnattachedAttachment</a>
- <a href="https://pkg.go.dev/github.com/anthropics/anthropic-sdk-go/v2">anthropic</a>.<a href="https://pkg.go.dev/github.com/anthropics/anthropic-sdk-go/v2#BetaGCPExternalKeyConfig">BetaGCPExternalKeyConfig</a>
- <a href="https://pkg.go.dev/github.com/anthropics/anthropic-sdk-go/v2">anthropic</a>.<a href="https://pkg.go.dev/github.com/anthropics/anthropic-sdk-go/v2#BetaOrganizationExternalKeyDeleteResponse">BetaOrganizationExternalKeyDeleteResponse</a>
- <a href="https://pkg.go.dev/github.com/anthropics/anthropic-sdk-go/v2">anthropic</a>.<a href="https://pkg.go.dev/github.com/anthropics/anthropic-sdk-go/v2#BetaOrganizationExternalKeyValidateResponse">BetaOrganizationExternalKeyValidateResponse</a>

Methods:

- <code title="post /v1/organizations/external_keys">client.Beta.Organization.ExternalKeys.<a href="https://pkg.go.dev/github.com/anthropics/anthropic-sdk-go/v2#BetaOrganizationExternalKeyService.New">New</a>(ctx <a href="https://pkg.go.dev/context">context</a>.<a href="https://pkg.go.dev/context#Context">Context</a>, body <a href="https://pkg.go.dev/github.com/anthropics/anthropic-sdk-go/v2">anthropic</a>.<a href="https://pkg.go.dev/github.com/anthropics/anthropic-sdk-go/v2#BetaOrganizationExternalKeyNewParams">BetaOrganizationExternalKeyNewParams</a>) (\*<a href="https://pkg.go.dev/github.com/anthropics/anthropic-sdk-go/v2">anthropic</a>.<a href="https://pkg.go.dev/github.com/anthropics/anthropic-sdk-go/v2#BetaExternalKey">BetaExternalKey</a>, <a href="https://pkg.go.dev/builtin#error">error</a>)</code>
- <code title="get /v1/organizations/external_keys/{external_key_id}">client.Beta.Organization.ExternalKeys.<a href="https://pkg.go.dev/github.com/anthropics/anthropic-sdk-go/v2#BetaOrganizationExternalKeyService.Get">Get</a>(ctx <a href="https://pkg.go.dev/context">context</a>.<a href="https://pkg.go.dev/context#Context">Context</a>, externalKeyID <a href="https://pkg.go.dev/builtin#string">string</a>) (\*<a href="https://pkg.go.dev/github.com/anthropics/anthropic-sdk-go/v2">anthropic</a>.<a href="https://pkg.go.dev/github.com/anthropics/anthropic-sdk-go/v2#BetaExternalKey">BetaExternalKey</a>, <a href="https://pkg.go.dev/builtin#error">error</a>)</code>
- <code title="post /v1/organizations/external_keys/{external_key_id}">client.Beta.Organization.ExternalKeys.<a href="https://pkg.go.dev/github.com/anthropics/anthropic-sdk-go/v2#BetaOrganizationExternalKeyService.Update">Update</a>(ctx <a href="https://pkg.go.dev/context">context</a>.<a href="https://pkg.go.dev/context#Context">Context</a>, externalKeyID <a href="https://pkg.go.dev/builtin#string">string</a>, body <a href="https://pkg.go.dev/github.com/anthropics/anthropic-sdk-go/v2">anthropic</a>.<a href="https://pkg.go.dev/github.com/anthropics/anthropic-sdk-go/v2#BetaOrganizationExternalKeyUpdateParams">BetaOrganizationExternalKeyUpdateParams</a>) (\*<a href="https://pkg.go.dev/github.com/anthropics/anthropic-sdk-go/v2">anthropic</a>.<a href="https://pkg.go.dev/github.com/anthropics/anthropic-sdk-go/v2#BetaExternalKey">BetaExternalKey</a>, <a href="https://pkg.go.dev/builtin#error">error</a>)</code>
- <code title="get /v1/organizations/external_keys">client.Beta.Organization.ExternalKeys.<a href="https://pkg.go.dev/github.com/anthropics/anthropic-sdk-go/v2#BetaOrganizationExternalKeyService.List">List</a>(ctx <a href="https://pkg.go.dev/context">context</a>.<a href="https://pkg.go.dev/context#Context">Context</a>, query <a href="https://pkg.go.dev/github.com/anthropics/anthropic-sdk-go/v2">anthropic</a>.<a href="https://pkg.go.dev/github.com/anthropics/anthropic-sdk-go/v2#BetaOrganizationExternalKeyListParams">BetaOrganizationExternalKeyListParams</a>) (\*<a href="https://pkg.go.dev/github.com/anthropics/anthropic-sdk-go/v2/packages/pagination">pagination</a>.<a href="https://pkg.go.dev/github.com/anthropics/anthropic-sdk-go/v2/packages/pagination#PageCursor">PageCursor</a>[<a href="https://pkg.go.dev/github.com/anthropics/anthropic-sdk-go/v2">anthropic</a>.<a href="https://pkg.go.dev/github.com/anthropics/anthropic-sdk-go/v2#BetaExternalKey">BetaExternalKey</a>], <a href="https://pkg.go.dev/builtin#error">error</a>)</code>
- <code title="delete /v1/organizations/external_keys/{external_key_id}">client.Beta.Organization.ExternalKeys.<a href="https://pkg.go.dev/github.com/anthropics/anthropic-sdk-go/v2#BetaOrganizationExternalKeyService.Delete">Delete</a>(ctx <a href="https://pkg.go.dev/context">context</a>.<a href="https://pkg.go.dev/context#Context">Context</a>, externalKeyID <a href="https://pkg.go.dev/builtin#string">string</a>) (\*<a href="https://pkg.go.dev/github.com/anthropics/anthropic-sdk-go/v2">anthropic</a>.<a href="https://pkg.go.dev/github.com/anthropics/anthropic-sdk-go/v2#BetaOrganizationExternalKeyDeleteResponse">BetaOrganizationExternalKeyDeleteResponse</a>, <a href="https://pkg.go.dev/builtin#error">error</a>)</code>
- <code title="post /v1/organizations/external_keys/{external_key_id}/validate">client.Beta.Organization.ExternalKeys.<a href="https://pkg.go.dev/github.com/anthropics/anthropic-sdk-go/v2#BetaOrganizationExternalKeyService.Validate">Validate</a>(ctx <a href="https://pkg.go.dev/context">context</a>.<a href="https://pkg.go.dev/context#Context">Context</a>, externalKeyID <a href="https://pkg.go.dev/builtin#string">string</a>) (\*<a href="https://pkg.go.dev/github.com/anthropics/anthropic-sdk-go/v2">anthropic</a>.<a href="https://pkg.go.dev/github.com/anthropics/anthropic-sdk-go/v2#BetaOrganizationExternalKeyValidateResponse">BetaOrganizationExternalKeyValidateResponse</a>, <a href="https://pkg.go.dev/builtin#error">error</a>)</code>

### Federation

#### Issuers

Params Types:

- <a href="https://pkg.go.dev/github.com/anthropics/anthropic-sdk-go/v2">anthropic</a>.<a href="https://pkg.go.dev/github.com/anthropics/anthropic-sdk-go/v2#BetaJWKSDiscoveryParam">BetaJWKSDiscoveryParam</a>
- <a href="https://pkg.go.dev/github.com/anthropics/anthropic-sdk-go/v2">anthropic</a>.<a href="https://pkg.go.dev/github.com/anthropics/anthropic-sdk-go/v2#BetaJWKSExplicitURLParam">BetaJWKSExplicitURLParam</a>
- <a href="https://pkg.go.dev/github.com/anthropics/anthropic-sdk-go/v2">anthropic</a>.<a href="https://pkg.go.dev/github.com/anthropics/anthropic-sdk-go/v2#BetaJWKSInlineParam">BetaJWKSInlineParam</a>

Response Types:

- <a href="https://pkg.go.dev/github.com/anthropics/anthropic-sdk-go/v2">anthropic</a>.<a href="https://pkg.go.dev/github.com/anthropics/anthropic-sdk-go/v2#BetaFederationIssuer">BetaFederationIssuer</a>
- <a href="https://pkg.go.dev/github.com/anthropics/anthropic-sdk-go/v2">anthropic</a>.<a href="https://pkg.go.dev/github.com/anthropics/anthropic-sdk-go/v2#BetaFederationIssuerPollStatus">BetaFederationIssuerPollStatus</a>
- <a href="https://pkg.go.dev/github.com/anthropics/anthropic-sdk-go/v2">anthropic</a>.<a href="https://pkg.go.dev/github.com/anthropics/anthropic-sdk-go/v2#BetaJWKSDiscovery">BetaJWKSDiscovery</a>
- <a href="https://pkg.go.dev/github.com/anthropics/anthropic-sdk-go/v2">anthropic</a>.<a href="https://pkg.go.dev/github.com/anthropics/anthropic-sdk-go/v2#BetaJWKSExplicitURL">BetaJWKSExplicitURL</a>
- <a href="https://pkg.go.dev/github.com/anthropics/anthropic-sdk-go/v2">anthropic</a>.<a href="https://pkg.go.dev/github.com/anthropics/anthropic-sdk-go/v2#BetaJWKSInline">BetaJWKSInline</a>

Methods:

- <code title="post /v1/organizations/federation_issuers">client.Beta.Organization.Federation.Issuers.<a href="https://pkg.go.dev/github.com/anthropics/anthropic-sdk-go/v2#BetaOrganizationFederationIssuerService.New">New</a>(ctx <a href="https://pkg.go.dev/context">context</a>.<a href="https://pkg.go.dev/context#Context">Context</a>, params <a href="https://pkg.go.dev/github.com/anthropics/anthropic-sdk-go/v2">anthropic</a>.<a href="https://pkg.go.dev/github.com/anthropics/anthropic-sdk-go/v2#BetaOrganizationFederationIssuerNewParams">BetaOrganizationFederationIssuerNewParams</a>) (\*<a href="https://pkg.go.dev/github.com/anthropics/anthropic-sdk-go/v2">anthropic</a>.<a href="https://pkg.go.dev/github.com/anthropics/anthropic-sdk-go/v2#BetaFederationIssuer">BetaFederationIssuer</a>, <a href="https://pkg.go.dev/builtin#error">error</a>)</code>
- <code title="get /v1/organizations/federation_issuers/{federation_issuer_id}">client.Beta.Organization.Federation.Issuers.<a href="https://pkg.go.dev/github.com/anthropics/anthropic-sdk-go/v2#BetaOrganizationFederationIssuerService.Get">Get</a>(ctx <a href="https://pkg.go.dev/context">context</a>.<a href="https://pkg.go.dev/context#Context">Context</a>, federationIssuerID <a href="https://pkg.go.dev/builtin#string">string</a>, query <a href="https://pkg.go.dev/github.com/anthropics/anthropic-sdk-go/v2">anthropic</a>.<a href="https://pkg.go.dev/github.com/anthropics/anthropic-sdk-go/v2#BetaOrganizationFederationIssuerGetParams">BetaOrganizationFederationIssuerGetParams</a>) (\*<a href="https://pkg.go.dev/github.com/anthropics/anthropic-sdk-go/v2">anthropic</a>.<a href="https://pkg.go.dev/github.com/anthropics/anthropic-sdk-go/v2#BetaFederationIssuer">BetaFederationIssuer</a>, <a href="https://pkg.go.dev/builtin#error">error</a>)</code>
- <code title="post /v1/organizations/federation_issuers/{federation_issuer_id}">client.Beta.Organization.Federation.Issuers.<a href="https://pkg.go.dev/github.com/anthropics/anthropic-sdk-go/v2#BetaOrganizationFederationIssuerService.Update">Update</a>(ctx <a href="https://pkg.go.dev/context">context</a>.<a href="https://pkg.go.dev/context#Context">Context</a>, federationIssuerID <a href="https://pkg.go.dev/builtin#string">string</a>, params <a href="https://pkg.go.dev/github.com/anthropics/anthropic-sdk-go/v2">anthropic</a>.<a href="https://pkg.go.dev/github.com/anthropics/anthropic-sdk-go/v2#BetaOrganizationFederationIssuerUpdateParams">BetaOrganizationFederationIssuerUpdateParams</a>) (\*<a href="https://pkg.go.dev/github.com/anthropics/anthropic-sdk-go/v2">anthropic</a>.<a href="https://pkg.go.dev/github.com/anthropics/anthropic-sdk-go/v2#BetaFederationIssuer">BetaFederationIssuer</a>, <a href="https://pkg.go.dev/builtin#error">error</a>)</code>
- <code title="get /v1/organizations/federation_issuers">client.Beta.Organization.Federation.Issuers.<a href="https://pkg.go.dev/github.com/anthropics/anthropic-sdk-go/v2#BetaOrganizationFederationIssuerService.List">List</a>(ctx <a href="https://pkg.go.dev/context">context</a>.<a href="https://pkg.go.dev/context#Context">Context</a>, params <a href="https://pkg.go.dev/github.com/anthropics/anthropic-sdk-go/v2">anthropic</a>.<a href="https://pkg.go.dev/github.com/anthropics/anthropic-sdk-go/v2#BetaOrganizationFederationIssuerListParams">BetaOrganizationFederationIssuerListParams</a>) (\*<a href="https://pkg.go.dev/github.com/anthropics/anthropic-sdk-go/v2/packages/pagination">pagination</a>.<a href="https://pkg.go.dev/github.com/anthropics/anthropic-sdk-go/v2/packages/pagination#PageCursor">PageCursor</a>[<a href="https://pkg.go.dev/github.com/anthropics/anthropic-sdk-go/v2">anthropic</a>.<a href="https://pkg.go.dev/github.com/anthropics/anthropic-sdk-go/v2#BetaFederationIssuer">BetaFederationIssuer</a>], <a href="https://pkg.go.dev/builtin#error">error</a>)</code>
- <code title="post /v1/organizations/federation_issuers/{federation_issuer_id}/archive">client.Beta.Organization.Federation.Issuers.<a href="https://pkg.go.dev/github.com/anthropics/anthropic-sdk-go/v2#BetaOrganizationFederationIssuerService.Archive">Archive</a>(ctx <a href="https://pkg.go.dev/context">context</a>.<a href="https://pkg.go.dev/context#Context">Context</a>, federationIssuerID <a href="https://pkg.go.dev/builtin#string">string</a>, body <a href="https://pkg.go.dev/github.com/anthropics/anthropic-sdk-go/v2">anthropic</a>.<a href="https://pkg.go.dev/github.com/anthropics/anthropic-sdk-go/v2#BetaOrganizationFederationIssuerArchiveParams">BetaOrganizationFederationIssuerArchiveParams</a>) (\*<a href="https://pkg.go.dev/github.com/anthropics/anthropic-sdk-go/v2">anthropic</a>.<a href="https://pkg.go.dev/github.com/anthropics/anthropic-sdk-go/v2#BetaFederationIssuer">BetaFederationIssuer</a>, <a href="https://pkg.go.dev/builtin#error">error</a>)</code>

#### Rules

Params Types:

- <a href="https://pkg.go.dev/github.com/anthropics/anthropic-sdk-go/v2">anthropic</a>.<a href="https://pkg.go.dev/github.com/anthropics/anthropic-sdk-go/v2#BetaFederationRuleMatchParam">BetaFederationRuleMatchParam</a>
- <a href="https://pkg.go.dev/github.com/anthropics/anthropic-sdk-go/v2">anthropic</a>.<a href="https://pkg.go.dev/github.com/anthropics/anthropic-sdk-go/v2#BetaServiceAccountTargetParam">BetaServiceAccountTargetParam</a>

Response Types:

- <a href="https://pkg.go.dev/github.com/anthropics/anthropic-sdk-go/v2">anthropic</a>.<a href="https://pkg.go.dev/github.com/anthropics/anthropic-sdk-go/v2#BetaFederationRule">BetaFederationRule</a>
- <a href="https://pkg.go.dev/github.com/anthropics/anthropic-sdk-go/v2">anthropic</a>.<a href="https://pkg.go.dev/github.com/anthropics/anthropic-sdk-go/v2#BetaFederationRuleMatch">BetaFederationRuleMatch</a>
- <a href="https://pkg.go.dev/github.com/anthropics/anthropic-sdk-go/v2">anthropic</a>.<a href="https://pkg.go.dev/github.com/anthropics/anthropic-sdk-go/v2#BetaFederationRuleWorkspace">BetaFederationRuleWorkspace</a>
- <a href="https://pkg.go.dev/github.com/anthropics/anthropic-sdk-go/v2">anthropic</a>.<a href="https://pkg.go.dev/github.com/anthropics/anthropic-sdk-go/v2#BetaServiceAccountTarget">BetaServiceAccountTarget</a>

Methods:

- <code title="post /v1/organizations/federation_rules">client.Beta.Organization.Federation.Rules.<a href="https://pkg.go.dev/github.com/anthropics/anthropic-sdk-go/v2#BetaOrganizationFederationRuleService.New">New</a>(ctx <a href="https://pkg.go.dev/context">context</a>.<a href="https://pkg.go.dev/context#Context">Context</a>, params <a href="https://pkg.go.dev/github.com/anthropics/anthropic-sdk-go/v2">anthropic</a>.<a href="https://pkg.go.dev/github.com/anthropics/anthropic-sdk-go/v2#BetaOrganizationFederationRuleNewParams">BetaOrganizationFederationRuleNewParams</a>) (\*<a href="https://pkg.go.dev/github.com/anthropics/anthropic-sdk-go/v2">anthropic</a>.<a href="https://pkg.go.dev/github.com/anthropics/anthropic-sdk-go/v2#BetaFederationRule">BetaFederationRule</a>, <a href="https://pkg.go.dev/builtin#error">error</a>)</code>
- <code title="get /v1/organizations/federation_rules/{federation_rule_id}">client.Beta.Organization.Federation.Rules.<a href="https://pkg.go.dev/github.com/anthropics/anthropic-sdk-go/v2#BetaOrganizationFederationRuleService.Get">Get</a>(ctx <a href="https://pkg.go.dev/context">context</a>.<a href="https://pkg.go.dev/context#Context">Context</a>, federationRuleID <a href="https://pkg.go.dev/builtin#string">string</a>, query <a href="https://pkg.go.dev/github.com/anthropics/anthropic-sdk-go/v2">anthropic</a>.<a href="https://pkg.go.dev/github.com/anthropics/anthropic-sdk-go/v2#BetaOrganizationFederationRuleGetParams">BetaOrganizationFederationRuleGetParams</a>) (\*<a href="https://pkg.go.dev/github.com/anthropics/anthropic-sdk-go/v2">anthropic</a>.<a href="https://pkg.go.dev/github.com/anthropics/anthropic-sdk-go/v2#BetaFederationRule">BetaFederationRule</a>, <a href="https://pkg.go.dev/builtin#error">error</a>)</code>
- <code title="post /v1/organizations/federation_rules/{federation_rule_id}">client.Beta.Organization.Federation.Rules.<a href="https://pkg.go.dev/github.com/anthropics/anthropic-sdk-go/v2#BetaOrganizationFederationRuleService.Update">Update</a>(ctx <a href="https://pkg.go.dev/context">context</a>.<a href="https://pkg.go.dev/context#Context">Context</a>, federationRuleID <a href="https://pkg.go.dev/builtin#string">string</a>, params <a href="https://pkg.go.dev/github.com/anthropics/anthropic-sdk-go/v2">anthropic</a>.<a href="https://pkg.go.dev/github.com/anthropics/anthropic-sdk-go/v2#BetaOrganizationFederationRuleUpdateParams">BetaOrganizationFederationRuleUpdateParams</a>) (\*<a href="https://pkg.go.dev/github.com/anthropics/anthropic-sdk-go/v2">anthropic</a>.<a href="https://pkg.go.dev/github.com/anthropics/anthropic-sdk-go/v2#BetaFederationRule">BetaFederationRule</a>, <a href="https://pkg.go.dev/builtin#error">error</a>)</code>
- <code title="get /v1/organizations/federation_rules">client.Beta.Organization.Federation.Rules.<a href="https://pkg.go.dev/github.com/anthropics/anthropic-sdk-go/v2#BetaOrganizationFederationRuleService.List">List</a>(ctx <a href="https://pkg.go.dev/context">context</a>.<a href="https://pkg.go.dev/context#Context">Context</a>, params <a href="https://pkg.go.dev/github.com/anthropics/anthropic-sdk-go/v2">anthropic</a>.<a href="https://pkg.go.dev/github.com/anthropics/anthropic-sdk-go/v2#BetaOrganizationFederationRuleListParams">BetaOrganizationFederationRuleListParams</a>) (\*<a href="https://pkg.go.dev/github.com/anthropics/anthropic-sdk-go/v2/packages/pagination">pagination</a>.<a href="https://pkg.go.dev/github.com/anthropics/anthropic-sdk-go/v2/packages/pagination#PageCursor">PageCursor</a>[<a href="https://pkg.go.dev/github.com/anthropics/anthropic-sdk-go/v2">anthropic</a>.<a href="https://pkg.go.dev/github.com/anthropics/anthropic-sdk-go/v2#BetaFederationRule">BetaFederationRule</a>], <a href="https://pkg.go.dev/builtin#error">error</a>)</code>
- <code title="post /v1/organizations/federation_rules/{federation_rule_id}/archive">client.Beta.Organization.Federation.Rules.<a href="https://pkg.go.dev/github.com/anthropics/anthropic-sdk-go/v2#BetaOrganizationFederationRuleService.Archive">Archive</a>(ctx <a href="https://pkg.go.dev/context">context</a>.<a href="https://pkg.go.dev/context#Context">Context</a>, federationRuleID <a href="https://pkg.go.dev/builtin#string">string</a>, body <a href="https://pkg.go.dev/github.com/anthropics/anthropic-sdk-go/v2">anthropic</a>.<a href="https://pkg.go.dev/github.com/anthropics/anthropic-sdk-go/v2#BetaOrganizationFederationRuleArchiveParams">BetaOrganizationFederationRuleArchiveParams</a>) (\*<a href="https://pkg.go.dev/github.com/anthropics/anthropic-sdk-go/v2">anthropic</a>.<a href="https://pkg.go.dev/github.com/anthropics/anthropic-sdk-go/v2#BetaFederationRule">BetaFederationRule</a>, <a href="https://pkg.go.dev/builtin#error">error</a>)</code>

##### Workspaces

Response Types:

- <a href="https://pkg.go.dev/github.com/anthropics/anthropic-sdk-go/v2">anthropic</a>.<a href="https://pkg.go.dev/github.com/anthropics/anthropic-sdk-go/v2#BetaOrganizationFederationRuleWorkspaceRemoveResponse">BetaOrganizationFederationRuleWorkspaceRemoveResponse</a>

Methods:

- <code title="get /v1/organizations/federation_rules/{federation_rule_id}/workspaces">client.Beta.Organization.Federation.Rules.Workspaces.<a href="https://pkg.go.dev/github.com/anthropics/anthropic-sdk-go/v2#BetaOrganizationFederationRuleWorkspaceService.List">List</a>(ctx <a href="https://pkg.go.dev/context">context</a>.<a href="https://pkg.go.dev/context#Context">Context</a>, federationRuleID <a href="https://pkg.go.dev/builtin#string">string</a>, params <a href="https://pkg.go.dev/github.com/anthropics/anthropic-sdk-go/v2">anthropic</a>.<a href="https://pkg.go.dev/github.com/anthropics/anthropic-sdk-go/v2#BetaOrganizationFederationRuleWorkspaceListParams">BetaOrganizationFederationRuleWorkspaceListParams</a>) (\*<a href="https://pkg.go.dev/github.com/anthropics/anthropic-sdk-go/v2/packages/pagination">pagination</a>.<a href="https://pkg.go.dev/github.com/anthropics/anthropic-sdk-go/v2/packages/pagination#PageCursor">PageCursor</a>[<a href="https://pkg.go.dev/github.com/anthropics/anthropic-sdk-go/v2">anthropic</a>.<a href="https://pkg.go.dev/github.com/anthropics/anthropic-sdk-go/v2#BetaFederationRuleWorkspace">BetaFederationRuleWorkspace</a>], <a href="https://pkg.go.dev/builtin#error">error</a>)</code>
- <code title="post /v1/organizations/federation_rules/{federation_rule_id}/workspaces">client.Beta.Organization.Federation.Rules.Workspaces.<a href="https://pkg.go.dev/github.com/anthropics/anthropic-sdk-go/v2#BetaOrganizationFederationRuleWorkspaceService.Add">Add</a>(ctx <a href="https://pkg.go.dev/context">context</a>.<a href="https://pkg.go.dev/context#Context">Context</a>, federationRuleID <a href="https://pkg.go.dev/builtin#string">string</a>, params <a href="https://pkg.go.dev/github.com/anthropics/anthropic-sdk-go/v2">anthropic</a>.<a href="https://pkg.go.dev/github.com/anthropics/anthropic-sdk-go/v2#BetaOrganizationFederationRuleWorkspaceAddParams">BetaOrganizationFederationRuleWorkspaceAddParams</a>) (\*<a href="https://pkg.go.dev/github.com/anthropics/anthropic-sdk-go/v2">anthropic</a>.<a href="https://pkg.go.dev/github.com/anthropics/anthropic-sdk-go/v2#BetaFederationRuleWorkspace">BetaFederationRuleWorkspace</a>, <a href="https://pkg.go.dev/builtin#error">error</a>)</code>
- <code title="delete /v1/organizations/federation_rules/{federation_rule_id}/workspaces/{workspace_id}">client.Beta.Organization.Federation.Rules.Workspaces.<a href="https://pkg.go.dev/github.com/anthropics/anthropic-sdk-go/v2#BetaOrganizationFederationRuleWorkspaceService.Remove">Remove</a>(ctx <a href="https://pkg.go.dev/context">context</a>.<a href="https://pkg.go.dev/context#Context">Context</a>, workspaceID <a href="https://pkg.go.dev/builtin#string">string</a>, params <a href="https://pkg.go.dev/github.com/anthropics/anthropic-sdk-go/v2">anthropic</a>.<a href="https://pkg.go.dev/github.com/anthropics/anthropic-sdk-go/v2#BetaOrganizationFederationRuleWorkspaceRemoveParams">BetaOrganizationFederationRuleWorkspaceRemoveParams</a>) (\*<a href="https://pkg.go.dev/github.com/anthropics/anthropic-sdk-go/v2">anthropic</a>.<a href="https://pkg.go.dev/github.com/anthropics/anthropic-sdk-go/v2#BetaOrganizationFederationRuleWorkspaceRemoveResponse">BetaOrganizationFederationRuleWorkspaceRemoveResponse</a>, <a href="https://pkg.go.dev/builtin#error">error</a>)</code>

### Invites

Response Types:

- <a href="https://pkg.go.dev/github.com/anthropics/anthropic-sdk-go/v2">anthropic</a>.<a href="https://pkg.go.dev/github.com/anthropics/anthropic-sdk-go/v2#BetaOrganizationInvite">BetaOrganizationInvite</a>
- <a href="https://pkg.go.dev/github.com/anthropics/anthropic-sdk-go/v2">anthropic</a>.<a href="https://pkg.go.dev/github.com/anthropics/anthropic-sdk-go/v2#BetaOrganizationInviteDeleteResponse">BetaOrganizationInviteDeleteResponse</a>

Methods:

- <code title="post /v1/organizations/invites">client.Beta.Organization.Invites.<a href="https://pkg.go.dev/github.com/anthropics/anthropic-sdk-go/v2#BetaOrganizationInviteService.New">New</a>(ctx <a href="https://pkg.go.dev/context">context</a>.<a href="https://pkg.go.dev/context#Context">Context</a>, body <a href="https://pkg.go.dev/github.com/anthropics/anthropic-sdk-go/v2">anthropic</a>.<a href="https://pkg.go.dev/github.com/anthropics/anthropic-sdk-go/v2#BetaOrganizationInviteNewParams">BetaOrganizationInviteNewParams</a>) (\*<a href="https://pkg.go.dev/github.com/anthropics/anthropic-sdk-go/v2">anthropic</a>.<a href="https://pkg.go.dev/github.com/anthropics/anthropic-sdk-go/v2#BetaOrganizationInvite">BetaOrganizationInvite</a>, <a href="https://pkg.go.dev/builtin#error">error</a>)</code>
- <code title="get /v1/organizations/invites/{invite_id}">client.Beta.Organization.Invites.<a href="https://pkg.go.dev/github.com/anthropics/anthropic-sdk-go/v2#BetaOrganizationInviteService.Get">Get</a>(ctx <a href="https://pkg.go.dev/context">context</a>.<a href="https://pkg.go.dev/context#Context">Context</a>, inviteID <a href="https://pkg.go.dev/builtin#string">string</a>) (\*<a href="https://pkg.go.dev/github.com/anthropics/anthropic-sdk-go/v2">anthropic</a>.<a href="https://pkg.go.dev/github.com/anthropics/anthropic-sdk-go/v2#BetaOrganizationInvite">BetaOrganizationInvite</a>, <a href="https://pkg.go.dev/builtin#error">error</a>)</code>
- <code title="get /v1/organizations/invites">client.Beta.Organization.Invites.<a href="https://pkg.go.dev/github.com/anthropics/anthropic-sdk-go/v2#BetaOrganizationInviteService.List">List</a>(ctx <a href="https://pkg.go.dev/context">context</a>.<a href="https://pkg.go.dev/context#Context">Context</a>, query <a href="https://pkg.go.dev/github.com/anthropics/anthropic-sdk-go/v2">anthropic</a>.<a href="https://pkg.go.dev/github.com/anthropics/anthropic-sdk-go/v2#BetaOrganizationInviteListParams">BetaOrganizationInviteListParams</a>) (\*<a href="https://pkg.go.dev/github.com/anthropics/anthropic-sdk-go/v2/packages/pagination">pagination</a>.<a href="https://pkg.go.dev/github.com/anthropics/anthropic-sdk-go/v2/packages/pagination#Page">Page</a>[<a href="https://pkg.go.dev/github.com/anthropics/anthropic-sdk-go/v2">anthropic</a>.<a href="https://pkg.go.dev/github.com/anthropics/anthropic-sdk-go/v2#BetaOrganizationInvite">BetaOrganizationInvite</a>], <a href="https://pkg.go.dev/builtin#error">error</a>)</code>
- <code title="delete /v1/organizations/invites/{invite_id}">client.Beta.Organization.Invites.<a href="https://pkg.go.dev/github.com/anthropics/anthropic-sdk-go/v2#BetaOrganizationInviteService.Delete">Delete</a>(ctx <a href="https://pkg.go.dev/context">context</a>.<a href="https://pkg.go.dev/context#Context">Context</a>, inviteID <a href="https://pkg.go.dev/builtin#string">string</a>) (\*<a href="https://pkg.go.dev/github.com/anthropics/anthropic-sdk-go/v2">anthropic</a>.<a href="https://pkg.go.dev/github.com/anthropics/anthropic-sdk-go/v2#BetaOrganizationInviteDeleteResponse">BetaOrganizationInviteDeleteResponse</a>, <a href="https://pkg.go.dev/builtin#error">error</a>)</code>

### ServiceAccounts

Response Types:

- <a href="https://pkg.go.dev/github.com/anthropics/anthropic-sdk-go/v2">anthropic</a>.<a href="https://pkg.go.dev/github.com/anthropics/anthropic-sdk-go/v2#BetaServiceAccount">BetaServiceAccount</a>
- <a href="https://pkg.go.dev/github.com/anthropics/anthropic-sdk-go/v2">anthropic</a>.<a href="https://pkg.go.dev/github.com/anthropics/anthropic-sdk-go/v2#BetaServiceAccountWorkspaceMember">BetaServiceAccountWorkspaceMember</a>

Methods:

- <code title="post /v1/organizations/service_accounts">client.Beta.Organization.ServiceAccounts.<a href="https://pkg.go.dev/github.com/anthropics/anthropic-sdk-go/v2#BetaOrganizationServiceAccountService.New">New</a>(ctx <a href="https://pkg.go.dev/context">context</a>.<a href="https://pkg.go.dev/context#Context">Context</a>, params <a href="https://pkg.go.dev/github.com/anthropics/anthropic-sdk-go/v2">anthropic</a>.<a href="https://pkg.go.dev/github.com/anthropics/anthropic-sdk-go/v2#BetaOrganizationServiceAccountNewParams">BetaOrganizationServiceAccountNewParams</a>) (\*<a href="https://pkg.go.dev/github.com/anthropics/anthropic-sdk-go/v2">anthropic</a>.<a href="https://pkg.go.dev/github.com/anthropics/anthropic-sdk-go/v2#BetaServiceAccount">BetaServiceAccount</a>, <a href="https://pkg.go.dev/builtin#error">error</a>)</code>
- <code title="get /v1/organizations/service_accounts/{service_account_id}">client.Beta.Organization.ServiceAccounts.<a href="https://pkg.go.dev/github.com/anthropics/anthropic-sdk-go/v2#BetaOrganizationServiceAccountService.Get">Get</a>(ctx <a href="https://pkg.go.dev/context">context</a>.<a href="https://pkg.go.dev/context#Context">Context</a>, serviceAccountID <a href="https://pkg.go.dev/builtin#string">string</a>, query <a href="https://pkg.go.dev/github.com/anthropics/anthropic-sdk-go/v2">anthropic</a>.<a href="https://pkg.go.dev/github.com/anthropics/anthropic-sdk-go/v2#BetaOrganizationServiceAccountGetParams">BetaOrganizationServiceAccountGetParams</a>) (\*<a href="https://pkg.go.dev/github.com/anthropics/anthropic-sdk-go/v2">anthropic</a>.<a href="https://pkg.go.dev/github.com/anthropics/anthropic-sdk-go/v2#BetaServiceAccount">BetaServiceAccount</a>, <a href="https://pkg.go.dev/builtin#error">error</a>)</code>
- <code title="post /v1/organizations/service_accounts/{service_account_id}">client.Beta.Organization.ServiceAccounts.<a href="https://pkg.go.dev/github.com/anthropics/anthropic-sdk-go/v2#BetaOrganizationServiceAccountService.Update">Update</a>(ctx <a href="https://pkg.go.dev/context">context</a>.<a href="https://pkg.go.dev/context#Context">Context</a>, serviceAccountID <a href="https://pkg.go.dev/builtin#string">string</a>, params <a href="https://pkg.go.dev/github.com/anthropics/anthropic-sdk-go/v2">anthropic</a>.<a href="https://pkg.go.dev/github.com/anthropics/anthropic-sdk-go/v2#BetaOrganizationServiceAccountUpdateParams">BetaOrganizationServiceAccountUpdateParams</a>) (\*<a href="https://pkg.go.dev/github.com/anthropics/anthropic-sdk-go/v2">anthropic</a>.<a href="https://pkg.go.dev/github.com/anthropics/anthropic-sdk-go/v2#BetaServiceAccount">BetaServiceAccount</a>, <a href="https://pkg.go.dev/builtin#error">error</a>)</code>
- <code title="get /v1/organizations/service_accounts">client.Beta.Organization.ServiceAccounts.<a href="https://pkg.go.dev/github.com/anthropics/anthropic-sdk-go/v2#BetaOrganizationServiceAccountService.List">List</a>(ctx <a href="https://pkg.go.dev/context">context</a>.<a href="https://pkg.go.dev/context#Context">Context</a>, params <a href="https://pkg.go.dev/github.com/anthropics/anthropic-sdk-go/v2">anthropic</a>.<a href="https://pkg.go.dev/github.com/anthropics/anthropic-sdk-go/v2#BetaOrganizationServiceAccountListParams">BetaOrganizationServiceAccountListParams</a>) (\*<a href="https://pkg.go.dev/github.com/anthropics/anthropic-sdk-go/v2/packages/pagination">pagination</a>.<a href="https://pkg.go.dev/github.com/anthropics/anthropic-sdk-go/v2/packages/pagination#PageCursor">PageCursor</a>[<a href="https://pkg.go.dev/github.com/anthropics/anthropic-sdk-go/v2">anthropic</a>.<a href="https://pkg.go.dev/github.com/anthropics/anthropic-sdk-go/v2#BetaServiceAccount">BetaServiceAccount</a>], <a href="https://pkg.go.dev/builtin#error">error</a>)</code>
- <code title="post /v1/organizations/service_accounts/{service_account_id}/archive">client.Beta.Organization.ServiceAccounts.<a href="https://pkg.go.dev/github.com/anthropics/anthropic-sdk-go/v2#BetaOrganizationServiceAccountService.Archive">Archive</a>(ctx <a href="https://pkg.go.dev/context">context</a>.<a href="https://pkg.go.dev/context#Context">Context</a>, serviceAccountID <a href="https://pkg.go.dev/builtin#string">string</a>, body <a href="https://pkg.go.dev/github.com/anthropics/anthropic-sdk-go/v2">anthropic</a>.<a href="https://pkg.go.dev/github.com/anthropics/anthropic-sdk-go/v2#BetaOrganizationServiceAccountArchiveParams">BetaOrganizationServiceAccountArchiveParams</a>) (\*<a href="https://pkg.go.dev/github.com/anthropics/anthropic-sdk-go/v2">anthropic</a>.<a href="https://pkg.go.dev/github.com/anthropics/anthropic-sdk-go/v2#BetaServiceAccount">BetaServiceAccount</a>, <a href="https://pkg.go.dev/builtin#error">error</a>)</code>

#### Workspaces

Response Types:

- <a href="https://pkg.go.dev/github.com/anthropics/anthropic-sdk-go/v2">anthropic</a>.<a href="https://pkg.go.dev/github.com/anthropics/anthropic-sdk-go/v2#BetaOrganizationServiceAccountWorkspaceRemoveResponse">BetaOrganizationServiceAccountWorkspaceRemoveResponse</a>

Methods:

- <code title="get /v1/organizations/service_accounts/{service_account_id}/workspaces">client.Beta.Organization.ServiceAccounts.Workspaces.<a href="https://pkg.go.dev/github.com/anthropics/anthropic-sdk-go/v2#BetaOrganizationServiceAccountWorkspaceService.List">List</a>(ctx <a href="https://pkg.go.dev/context">context</a>.<a href="https://pkg.go.dev/context#Context">Context</a>, serviceAccountID <a href="https://pkg.go.dev/builtin#string">string</a>, params <a href="https://pkg.go.dev/github.com/anthropics/anthropic-sdk-go/v2">anthropic</a>.<a href="https://pkg.go.dev/github.com/anthropics/anthropic-sdk-go/v2#BetaOrganizationServiceAccountWorkspaceListParams">BetaOrganizationServiceAccountWorkspaceListParams</a>) (\*<a href="https://pkg.go.dev/github.com/anthropics/anthropic-sdk-go/v2/packages/pagination">pagination</a>.<a href="https://pkg.go.dev/github.com/anthropics/anthropic-sdk-go/v2/packages/pagination#PageCursor">PageCursor</a>[<a href="https://pkg.go.dev/github.com/anthropics/anthropic-sdk-go/v2">anthropic</a>.<a href="https://pkg.go.dev/github.com/anthropics/anthropic-sdk-go/v2#BetaServiceAccountWorkspaceMember">BetaServiceAccountWorkspaceMember</a>], <a href="https://pkg.go.dev/builtin#error">error</a>)</code>
- <code title="post /v1/organizations/service_accounts/{service_account_id}/workspaces">client.Beta.Organization.ServiceAccounts.Workspaces.<a href="https://pkg.go.dev/github.com/anthropics/anthropic-sdk-go/v2#BetaOrganizationServiceAccountWorkspaceService.Add">Add</a>(ctx <a href="https://pkg.go.dev/context">context</a>.<a href="https://pkg.go.dev/context#Context">Context</a>, serviceAccountID <a href="https://pkg.go.dev/builtin#string">string</a>, params <a href="https://pkg.go.dev/github.com/anthropics/anthropic-sdk-go/v2">anthropic</a>.<a href="https://pkg.go.dev/github.com/anthropics/anthropic-sdk-go/v2#BetaOrganizationServiceAccountWorkspaceAddParams">BetaOrganizationServiceAccountWorkspaceAddParams</a>) (\*<a href="https://pkg.go.dev/github.com/anthropics/anthropic-sdk-go/v2">anthropic</a>.<a href="https://pkg.go.dev/github.com/anthropics/anthropic-sdk-go/v2#BetaServiceAccountWorkspaceMember">BetaServiceAccountWorkspaceMember</a>, <a href="https://pkg.go.dev/builtin#error">error</a>)</code>
- <code title="delete /v1/organizations/service_accounts/{service_account_id}/workspaces/{workspace_id}">client.Beta.Organization.ServiceAccounts.Workspaces.<a href="https://pkg.go.dev/github.com/anthropics/anthropic-sdk-go/v2#BetaOrganizationServiceAccountWorkspaceService.Remove">Remove</a>(ctx <a href="https://pkg.go.dev/context">context</a>.<a href="https://pkg.go.dev/context#Context">Context</a>, workspaceID <a href="https://pkg.go.dev/builtin#string">string</a>, params <a href="https://pkg.go.dev/github.com/anthropics/anthropic-sdk-go/v2">anthropic</a>.<a href="https://pkg.go.dev/github.com/anthropics/anthropic-sdk-go/v2#BetaOrganizationServiceAccountWorkspaceRemoveParams">BetaOrganizationServiceAccountWorkspaceRemoveParams</a>) (\*<a href="https://pkg.go.dev/github.com/anthropics/anthropic-sdk-go/v2">anthropic</a>.<a href="https://pkg.go.dev/github.com/anthropics/anthropic-sdk-go/v2#BetaOrganizationServiceAccountWorkspaceRemoveResponse">BetaOrganizationServiceAccountWorkspaceRemoveResponse</a>, <a href="https://pkg.go.dev/builtin#error">error</a>)</code>

### ExternalStorage

Params Types:

- <a href="https://pkg.go.dev/github.com/anthropics/anthropic-sdk-go/v2">anthropic</a>.<a href="https://pkg.go.dev/github.com/anthropics/anthropic-sdk-go/v2#BetaAWSExternalStorageConfigParam">BetaAWSExternalStorageConfigParam</a>
- <a href="https://pkg.go.dev/github.com/anthropics/anthropic-sdk-go/v2">anthropic</a>.<a href="https://pkg.go.dev/github.com/anthropics/anthropic-sdk-go/v2#BetaGCPExternalStorageConfigParam">BetaGCPExternalStorageConfigParam</a>

Response Types:

- <a href="https://pkg.go.dev/github.com/anthropics/anthropic-sdk-go/v2">anthropic</a>.<a href="https://pkg.go.dev/github.com/anthropics/anthropic-sdk-go/v2#BetaActiveExternalStorageStatus">BetaActiveExternalStorageStatus</a>
- <a href="https://pkg.go.dev/github.com/anthropics/anthropic-sdk-go/v2">anthropic</a>.<a href="https://pkg.go.dev/github.com/anthropics/anthropic-sdk-go/v2#BetaAvailableExternalStorageStatus">BetaAvailableExternalStorageStatus</a>
- <a href="https://pkg.go.dev/github.com/anthropics/anthropic-sdk-go/v2">anthropic</a>.<a href="https://pkg.go.dev/github.com/anthropics/anthropic-sdk-go/v2#BetaAWSExternalStorageConfig">BetaAWSExternalStorageConfig</a>
- <a href="https://pkg.go.dev/github.com/anthropics/anthropic-sdk-go/v2">anthropic</a>.<a href="https://pkg.go.dev/github.com/anthropics/anthropic-sdk-go/v2#BetaDeletedExternalStorage">BetaDeletedExternalStorage</a>
- <a href="https://pkg.go.dev/github.com/anthropics/anthropic-sdk-go/v2">anthropic</a>.<a href="https://pkg.go.dev/github.com/anthropics/anthropic-sdk-go/v2#BetaDrainingExternalStorageStatus">BetaDrainingExternalStorageStatus</a>
- <a href="https://pkg.go.dev/github.com/anthropics/anthropic-sdk-go/v2">anthropic</a>.<a href="https://pkg.go.dev/github.com/anthropics/anthropic-sdk-go/v2#BetaExternalStorage">BetaExternalStorage</a>
- <a href="https://pkg.go.dev/github.com/anthropics/anthropic-sdk-go/v2">anthropic</a>.<a href="https://pkg.go.dev/github.com/anthropics/anthropic-sdk-go/v2#BetaExternalStorageFailedCheck">BetaExternalStorageFailedCheck</a>
- <a href="https://pkg.go.dev/github.com/anthropics/anthropic-sdk-go/v2">anthropic</a>.<a href="https://pkg.go.dev/github.com/anthropics/anthropic-sdk-go/v2#BetaExternalStorageInUseErrorDetails">BetaExternalStorageInUseErrorDetails</a>
- <a href="https://pkg.go.dev/github.com/anthropics/anthropic-sdk-go/v2">anthropic</a>.<a href="https://pkg.go.dev/github.com/anthropics/anthropic-sdk-go/v2#BetaExternalStorageInWorkspacePolicyErrorDetails">BetaExternalStorageInWorkspacePolicyErrorDetails</a>
- <a href="https://pkg.go.dev/github.com/anthropics/anthropic-sdk-go/v2">anthropic</a>.<a href="https://pkg.go.dev/github.com/anthropics/anthropic-sdk-go/v2#BetaExternalStorageNotAvailableErrorDetails">BetaExternalStorageNotAvailableErrorDetails</a>
- <a href="https://pkg.go.dev/github.com/anthropics/anthropic-sdk-go/v2">anthropic</a>.<a href="https://pkg.go.dev/github.com/anthropics/anthropic-sdk-go/v2#BetaGCPExternalStorageConfig">BetaGCPExternalStorageConfig</a>
- <a href="https://pkg.go.dev/github.com/anthropics/anthropic-sdk-go/v2">anthropic</a>.<a href="https://pkg.go.dev/github.com/anthropics/anthropic-sdk-go/v2#BetaGrantRequiredErrorDetails">BetaGrantRequiredErrorDetails</a>
- <a href="https://pkg.go.dev/github.com/anthropics/anthropic-sdk-go/v2">anthropic</a>.<a href="https://pkg.go.dev/github.com/anthropics/anthropic-sdk-go/v2#BetaInvalidStorageARNErrorDetails">BetaInvalidStorageARNErrorDetails</a>
- <a href="https://pkg.go.dev/github.com/anthropics/anthropic-sdk-go/v2">anthropic</a>.<a href="https://pkg.go.dev/github.com/anthropics/anthropic-sdk-go/v2#BetaPendingConfigurationExternalStorageStatus">BetaPendingConfigurationExternalStorageStatus</a>
- <a href="https://pkg.go.dev/github.com/anthropics/anthropic-sdk-go/v2">anthropic</a>.<a href="https://pkg.go.dev/github.com/anthropics/anthropic-sdk-go/v2#BetaProviderNotAllowedErrorDetails">BetaProviderNotAllowedErrorDetails</a>
- <a href="https://pkg.go.dev/github.com/anthropics/anthropic-sdk-go/v2">anthropic</a>.<a href="https://pkg.go.dev/github.com/anthropics/anthropic-sdk-go/v2#BetaStorageAlreadyRegisteredErrorDetails">BetaStorageAlreadyRegisteredErrorDetails</a>
- <a href="https://pkg.go.dev/github.com/anthropics/anthropic-sdk-go/v2">anthropic</a>.<a href="https://pkg.go.dev/github.com/anthropics/anthropic-sdk-go/v2#BetaStorageAttachLimitReachedErrorDetails">BetaStorageAttachLimitReachedErrorDetails</a>
- <a href="https://pkg.go.dev/github.com/anthropics/anthropic-sdk-go/v2">anthropic</a>.<a href="https://pkg.go.dev/github.com/anthropics/anthropic-sdk-go/v2#BetaStorageCapacityReachedErrorDetails">BetaStorageCapacityReachedErrorDetails</a>
- <a href="https://pkg.go.dev/github.com/anthropics/anthropic-sdk-go/v2">anthropic</a>.<a href="https://pkg.go.dev/github.com/anthropics/anthropic-sdk-go/v2#BetaStorageChangedConcurrentlyErrorDetails">BetaStorageChangedConcurrentlyErrorDetails</a>
- <a href="https://pkg.go.dev/github.com/anthropics/anthropic-sdk-go/v2">anthropic</a>.<a href="https://pkg.go.dev/github.com/anthropics/anthropic-sdk-go/v2#BetaStorageNotAttachableErrorDetails">BetaStorageNotAttachableErrorDetails</a>
- <a href="https://pkg.go.dev/github.com/anthropics/anthropic-sdk-go/v2">anthropic</a>.<a href="https://pkg.go.dev/github.com/anthropics/anthropic-sdk-go/v2#BetaStorageProfileStillRequiredErrorDetails">BetaStorageProfileStillRequiredErrorDetails</a>
- <a href="https://pkg.go.dev/github.com/anthropics/anthropic-sdk-go/v2">anthropic</a>.<a href="https://pkg.go.dev/github.com/anthropics/anthropic-sdk-go/v2#BetaStorageVerificationFailedErrorDetails">BetaStorageVerificationFailedErrorDetails</a>
- <a href="https://pkg.go.dev/github.com/anthropics/anthropic-sdk-go/v2">anthropic</a>.<a href="https://pkg.go.dev/github.com/anthropics/anthropic-sdk-go/v2#BetaUnsupportedRegionErrorDetails">BetaUnsupportedRegionErrorDetails</a>

Methods:

- <code title="post /v1/organizations/external_storage">client.Beta.Organization.ExternalStorage.<a href="https://pkg.go.dev/github.com/anthropics/anthropic-sdk-go/v2#BetaOrganizationExternalStorageService.New">New</a>(ctx <a href="https://pkg.go.dev/context">context</a>.<a href="https://pkg.go.dev/context#Context">Context</a>, params <a href="https://pkg.go.dev/github.com/anthropics/anthropic-sdk-go/v2">anthropic</a>.<a href="https://pkg.go.dev/github.com/anthropics/anthropic-sdk-go/v2#BetaOrganizationExternalStorageNewParams">BetaOrganizationExternalStorageNewParams</a>) (\*<a href="https://pkg.go.dev/github.com/anthropics/anthropic-sdk-go/v2">anthropic</a>.<a href="https://pkg.go.dev/github.com/anthropics/anthropic-sdk-go/v2#BetaExternalStorage">BetaExternalStorage</a>, <a href="https://pkg.go.dev/builtin#error">error</a>)</code>
- <code title="get /v1/organizations/external_storage/{external_storage_id}">client.Beta.Organization.ExternalStorage.<a href="https://pkg.go.dev/github.com/anthropics/anthropic-sdk-go/v2#BetaOrganizationExternalStorageService.Get">Get</a>(ctx <a href="https://pkg.go.dev/context">context</a>.<a href="https://pkg.go.dev/context#Context">Context</a>, externalStorageID <a href="https://pkg.go.dev/builtin#string">string</a>, query <a href="https://pkg.go.dev/github.com/anthropics/anthropic-sdk-go/v2">anthropic</a>.<a href="https://pkg.go.dev/github.com/anthropics/anthropic-sdk-go/v2#BetaOrganizationExternalStorageGetParams">BetaOrganizationExternalStorageGetParams</a>) (\*<a href="https://pkg.go.dev/github.com/anthropics/anthropic-sdk-go/v2">anthropic</a>.<a href="https://pkg.go.dev/github.com/anthropics/anthropic-sdk-go/v2#BetaExternalStorage">BetaExternalStorage</a>, <a href="https://pkg.go.dev/builtin#error">error</a>)</code>
- <code title="post /v1/organizations/external_storage/{external_storage_id}">client.Beta.Organization.ExternalStorage.<a href="https://pkg.go.dev/github.com/anthropics/anthropic-sdk-go/v2#BetaOrganizationExternalStorageService.Update">Update</a>(ctx <a href="https://pkg.go.dev/context">context</a>.<a href="https://pkg.go.dev/context#Context">Context</a>, externalStorageID <a href="https://pkg.go.dev/builtin#string">string</a>, params <a href="https://pkg.go.dev/github.com/anthropics/anthropic-sdk-go/v2">anthropic</a>.<a href="https://pkg.go.dev/github.com/anthropics/anthropic-sdk-go/v2#BetaOrganizationExternalStorageUpdateParams">BetaOrganizationExternalStorageUpdateParams</a>) (\*<a href="https://pkg.go.dev/github.com/anthropics/anthropic-sdk-go/v2">anthropic</a>.<a href="https://pkg.go.dev/github.com/anthropics/anthropic-sdk-go/v2#BetaExternalStorage">BetaExternalStorage</a>, <a href="https://pkg.go.dev/builtin#error">error</a>)</code>
- <code title="get /v1/organizations/external_storage">client.Beta.Organization.ExternalStorage.<a href="https://pkg.go.dev/github.com/anthropics/anthropic-sdk-go/v2#BetaOrganizationExternalStorageService.List">List</a>(ctx <a href="https://pkg.go.dev/context">context</a>.<a href="https://pkg.go.dev/context#Context">Context</a>, params <a href="https://pkg.go.dev/github.com/anthropics/anthropic-sdk-go/v2">anthropic</a>.<a href="https://pkg.go.dev/github.com/anthropics/anthropic-sdk-go/v2#BetaOrganizationExternalStorageListParams">BetaOrganizationExternalStorageListParams</a>) (\*<a href="https://pkg.go.dev/github.com/anthropics/anthropic-sdk-go/v2/packages/pagination">pagination</a>.<a href="https://pkg.go.dev/github.com/anthropics/anthropic-sdk-go/v2/packages/pagination#PageCursor">PageCursor</a>[<a href="https://pkg.go.dev/github.com/anthropics/anthropic-sdk-go/v2">anthropic</a>.<a href="https://pkg.go.dev/github.com/anthropics/anthropic-sdk-go/v2#BetaExternalStorage">BetaExternalStorage</a>], <a href="https://pkg.go.dev/builtin#error">error</a>)</code>
- <code title="delete /v1/organizations/external_storage/{external_storage_id}">client.Beta.Organization.ExternalStorage.<a href="https://pkg.go.dev/github.com/anthropics/anthropic-sdk-go/v2#BetaOrganizationExternalStorageService.Delete">Delete</a>(ctx <a href="https://pkg.go.dev/context">context</a>.<a href="https://pkg.go.dev/context#Context">Context</a>, externalStorageID <a href="https://pkg.go.dev/builtin#string">string</a>, body <a href="https://pkg.go.dev/github.com/anthropics/anthropic-sdk-go/v2">anthropic</a>.<a href="https://pkg.go.dev/github.com/anthropics/anthropic-sdk-go/v2#BetaOrganizationExternalStorageDeleteParams">BetaOrganizationExternalStorageDeleteParams</a>) (\*<a href="https://pkg.go.dev/github.com/anthropics/anthropic-sdk-go/v2">anthropic</a>.<a href="https://pkg.go.dev/github.com/anthropics/anthropic-sdk-go/v2#BetaDeletedExternalStorage">BetaDeletedExternalStorage</a>, <a href="https://pkg.go.dev/builtin#error">error</a>)</code>
- <code title="post /v1/organizations/external_storage/{external_storage_id}/activate">client.Beta.Organization.ExternalStorage.<a href="https://pkg.go.dev/github.com/anthropics/anthropic-sdk-go/v2#BetaOrganizationExternalStorageService.Activate">Activate</a>(ctx <a href="https://pkg.go.dev/context">context</a>.<a href="https://pkg.go.dev/context#Context">Context</a>, externalStorageID <a href="https://pkg.go.dev/builtin#string">string</a>, body <a href="https://pkg.go.dev/github.com/anthropics/anthropic-sdk-go/v2">anthropic</a>.<a href="https://pkg.go.dev/github.com/anthropics/anthropic-sdk-go/v2#BetaOrganizationExternalStorageActivateParams">BetaOrganizationExternalStorageActivateParams</a>) (\*<a href="https://pkg.go.dev/github.com/anthropics/anthropic-sdk-go/v2">anthropic</a>.<a href="https://pkg.go.dev/github.com/anthropics/anthropic-sdk-go/v2#BetaExternalStorage">BetaExternalStorage</a>, <a href="https://pkg.go.dev/builtin#error">error</a>)</code>

### Providers

#### Google

##### Projects

###### DataControls

Params Types:

- <a href="https://pkg.go.dev/github.com/anthropics/anthropic-sdk-go/v2">anthropic</a>.<a href="https://pkg.go.dev/github.com/anthropics/anthropic-sdk-go/v2#BetaGoogleManagedProjectBucketReferenceParam">BetaGoogleManagedProjectBucketReferenceParam</a>
- <a href="https://pkg.go.dev/github.com/anthropics/anthropic-sdk-go/v2">anthropic</a>.<a href="https://pkg.go.dev/github.com/anthropics/anthropic-sdk-go/v2#BetaGoogleManagedProjectCMEKControlParamsUnion">BetaGoogleManagedProjectCMEKControlParamsUnion</a>
- <a href="https://pkg.go.dev/github.com/anthropics/anthropic-sdk-go/v2">anthropic</a>.<a href="https://pkg.go.dev/github.com/anthropics/anthropic-sdk-go/v2#BetaGoogleManagedProjectCMEKDisabledParams">BetaGoogleManagedProjectCMEKDisabledParams</a>
- <a href="https://pkg.go.dev/github.com/anthropics/anthropic-sdk-go/v2">anthropic</a>.<a href="https://pkg.go.dev/github.com/anthropics/anthropic-sdk-go/v2#BetaGoogleManagedProjectCMEKEnabledParams">BetaGoogleManagedProjectCMEKEnabledParams</a>
- <a href="https://pkg.go.dev/github.com/anthropics/anthropic-sdk-go/v2">anthropic</a>.<a href="https://pkg.go.dev/github.com/anthropics/anthropic-sdk-go/v2#BetaGoogleManagedProjectStorageControlParamsUnion">BetaGoogleManagedProjectStorageControlParamsUnion</a>
- <a href="https://pkg.go.dev/github.com/anthropics/anthropic-sdk-go/v2">anthropic</a>.<a href="https://pkg.go.dev/github.com/anthropics/anthropic-sdk-go/v2#BetaGoogleManagedProjectStorageDisabledParams">BetaGoogleManagedProjectStorageDisabledParams</a>
- <a href="https://pkg.go.dev/github.com/anthropics/anthropic-sdk-go/v2">anthropic</a>.<a href="https://pkg.go.dev/github.com/anthropics/anthropic-sdk-go/v2#BetaGoogleManagedProjectStorageEnabledParams">BetaGoogleManagedProjectStorageEnabledParams</a>

Response Types:

- <a href="https://pkg.go.dev/github.com/anthropics/anthropic-sdk-go/v2">anthropic</a>.<a href="https://pkg.go.dev/github.com/anthropics/anthropic-sdk-go/v2#BetaGoogleManagedProjectCMEKControlUnion">BetaGoogleManagedProjectCMEKControlUnion</a>
- <a href="https://pkg.go.dev/github.com/anthropics/anthropic-sdk-go/v2">anthropic</a>.<a href="https://pkg.go.dev/github.com/anthropics/anthropic-sdk-go/v2#BetaGoogleManagedProjectCMEKDisabled">BetaGoogleManagedProjectCMEKDisabled</a>
- <a href="https://pkg.go.dev/github.com/anthropics/anthropic-sdk-go/v2">anthropic</a>.<a href="https://pkg.go.dev/github.com/anthropics/anthropic-sdk-go/v2#BetaGoogleManagedProjectCMEKEnabled">BetaGoogleManagedProjectCMEKEnabled</a>
- <a href="https://pkg.go.dev/github.com/anthropics/anthropic-sdk-go/v2">anthropic</a>.<a href="https://pkg.go.dev/github.com/anthropics/anthropic-sdk-go/v2#BetaGoogleManagedProjectCMEKRegionActive">BetaGoogleManagedProjectCMEKRegionActive</a>
- <a href="https://pkg.go.dev/github.com/anthropics/anthropic-sdk-go/v2">anthropic</a>.<a href="https://pkg.go.dev/github.com/anthropics/anthropic-sdk-go/v2#BetaGoogleManagedProjectCMEKRegionFailed">BetaGoogleManagedProjectCMEKRegionFailed</a>
- <a href="https://pkg.go.dev/github.com/anthropics/anthropic-sdk-go/v2">anthropic</a>.<a href="https://pkg.go.dev/github.com/anthropics/anthropic-sdk-go/v2#BetaGoogleManagedProjectCMEKRegionNotConfigured">BetaGoogleManagedProjectCMEKRegionNotConfigured</a>
- <a href="https://pkg.go.dev/github.com/anthropics/anthropic-sdk-go/v2">anthropic</a>.<a href="https://pkg.go.dev/github.com/anthropics/anthropic-sdk-go/v2#BetaGoogleManagedProjectCMEKRegionPending">BetaGoogleManagedProjectCMEKRegionPending</a>
- <a href="https://pkg.go.dev/github.com/anthropics/anthropic-sdk-go/v2">anthropic</a>.<a href="https://pkg.go.dev/github.com/anthropics/anthropic-sdk-go/v2#BetaGoogleManagedProjectCMEKRegionStatusUnion">BetaGoogleManagedProjectCMEKRegionStatusUnion</a>
- <a href="https://pkg.go.dev/github.com/anthropics/anthropic-sdk-go/v2">anthropic</a>.<a href="https://pkg.go.dev/github.com/anthropics/anthropic-sdk-go/v2#BetaGoogleManagedProjectCMEKRegionSuspended">BetaGoogleManagedProjectCMEKRegionSuspended</a>
- <a href="https://pkg.go.dev/github.com/anthropics/anthropic-sdk-go/v2">anthropic</a>.<a href="https://pkg.go.dev/github.com/anthropics/anthropic-sdk-go/v2#BetaGoogleManagedProjectDataControls">BetaGoogleManagedProjectDataControls</a>
- <a href="https://pkg.go.dev/github.com/anthropics/anthropic-sdk-go/v2">anthropic</a>.<a href="https://pkg.go.dev/github.com/anthropics/anthropic-sdk-go/v2#BetaGoogleManagedProjectEffectiveBucket">BetaGoogleManagedProjectEffectiveBucket</a>
- <a href="https://pkg.go.dev/github.com/anthropics/anthropic-sdk-go/v2">anthropic</a>.<a href="https://pkg.go.dev/github.com/anthropics/anthropic-sdk-go/v2#BetaGoogleManagedProjectRetiredBucket">BetaGoogleManagedProjectRetiredBucket</a>
- <a href="https://pkg.go.dev/github.com/anthropics/anthropic-sdk-go/v2">anthropic</a>.<a href="https://pkg.go.dev/github.com/anthropics/anthropic-sdk-go/v2#BetaGoogleManagedProjectRetiredKey">BetaGoogleManagedProjectRetiredKey</a>
- <a href="https://pkg.go.dev/github.com/anthropics/anthropic-sdk-go/v2">anthropic</a>.<a href="https://pkg.go.dev/github.com/anthropics/anthropic-sdk-go/v2#BetaGoogleManagedProjectStorageBucket">BetaGoogleManagedProjectStorageBucket</a>
- <a href="https://pkg.go.dev/github.com/anthropics/anthropic-sdk-go/v2">anthropic</a>.<a href="https://pkg.go.dev/github.com/anthropics/anthropic-sdk-go/v2#BetaGoogleManagedProjectStorageControlUnion">BetaGoogleManagedProjectStorageControlUnion</a>
- <a href="https://pkg.go.dev/github.com/anthropics/anthropic-sdk-go/v2">anthropic</a>.<a href="https://pkg.go.dev/github.com/anthropics/anthropic-sdk-go/v2#BetaGoogleManagedProjectStorageDisabled">BetaGoogleManagedProjectStorageDisabled</a>
- <a href="https://pkg.go.dev/github.com/anthropics/anthropic-sdk-go/v2">anthropic</a>.<a href="https://pkg.go.dev/github.com/anthropics/anthropic-sdk-go/v2#BetaGoogleManagedProjectStorageEnabled">BetaGoogleManagedProjectStorageEnabled</a>
- <a href="https://pkg.go.dev/github.com/anthropics/anthropic-sdk-go/v2">anthropic</a>.<a href="https://pkg.go.dev/github.com/anthropics/anthropic-sdk-go/v2#BetaGoogleManagedProjectStorageFailedCheck">BetaGoogleManagedProjectStorageFailedCheck</a>
- <a href="https://pkg.go.dev/github.com/anthropics/anthropic-sdk-go/v2">anthropic</a>.<a href="https://pkg.go.dev/github.com/anthropics/anthropic-sdk-go/v2#BetaGoogleManagedProjectStorageRegionActive">BetaGoogleManagedProjectStorageRegionActive</a>
- <a href="https://pkg.go.dev/github.com/anthropics/anthropic-sdk-go/v2">anthropic</a>.<a href="https://pkg.go.dev/github.com/anthropics/anthropic-sdk-go/v2#BetaGoogleManagedProjectStorageRegionFailed">BetaGoogleManagedProjectStorageRegionFailed</a>
- <a href="https://pkg.go.dev/github.com/anthropics/anthropic-sdk-go/v2">anthropic</a>.<a href="https://pkg.go.dev/github.com/anthropics/anthropic-sdk-go/v2#BetaGoogleManagedProjectStorageRegionNotConfigured">BetaGoogleManagedProjectStorageRegionNotConfigured</a>
- <a href="https://pkg.go.dev/github.com/anthropics/anthropic-sdk-go/v2">anthropic</a>.<a href="https://pkg.go.dev/github.com/anthropics/anthropic-sdk-go/v2#BetaGoogleManagedProjectStorageRegionPending">BetaGoogleManagedProjectStorageRegionPending</a>
- <a href="https://pkg.go.dev/github.com/anthropics/anthropic-sdk-go/v2">anthropic</a>.<a href="https://pkg.go.dev/github.com/anthropics/anthropic-sdk-go/v2#BetaGoogleManagedProjectStorageRegionStatusUnion">BetaGoogleManagedProjectStorageRegionStatusUnion</a>
- <a href="https://pkg.go.dev/github.com/anthropics/anthropic-sdk-go/v2">anthropic</a>.<a href="https://pkg.go.dev/github.com/anthropics/anthropic-sdk-go/v2#BetaGoogleManagedProjectStorageRegionSuspended">BetaGoogleManagedProjectStorageRegionSuspended</a>

Methods:

- <code title="get /v1/organizations/providers/google/projects/{project_number}/data_controls">client.Beta.Organization.Providers.Google.Projects.DataControls.<a href="https://pkg.go.dev/github.com/anthropics/anthropic-sdk-go/v2#BetaOrganizationProviderGoogleProjectDataControlService.Get">Get</a>(ctx <a href="https://pkg.go.dev/context">context</a>.<a href="https://pkg.go.dev/context#Context">Context</a>, projectNumber <a href="https://pkg.go.dev/builtin#string">string</a>, query <a href="https://pkg.go.dev/github.com/anthropics/anthropic-sdk-go/v2">anthropic</a>.<a href="https://pkg.go.dev/github.com/anthropics/anthropic-sdk-go/v2#BetaOrganizationProviderGoogleProjectDataControlGetParams">BetaOrganizationProviderGoogleProjectDataControlGetParams</a>) (\*<a href="https://pkg.go.dev/github.com/anthropics/anthropic-sdk-go/v2">anthropic</a>.<a href="https://pkg.go.dev/github.com/anthropics/anthropic-sdk-go/v2#BetaGoogleManagedProjectDataControls">BetaGoogleManagedProjectDataControls</a>, <a href="https://pkg.go.dev/builtin#error">error</a>)</code>
- <code title="post /v1/organizations/providers/google/projects/{project_number}/data_controls">client.Beta.Organization.Providers.Google.Projects.DataControls.<a href="https://pkg.go.dev/github.com/anthropics/anthropic-sdk-go/v2#BetaOrganizationProviderGoogleProjectDataControlService.Update">Update</a>(ctx <a href="https://pkg.go.dev/context">context</a>.<a href="https://pkg.go.dev/context#Context">Context</a>, projectNumber <a href="https://pkg.go.dev/builtin#string">string</a>, params <a href="https://pkg.go.dev/github.com/anthropics/anthropic-sdk-go/v2">anthropic</a>.<a href="https://pkg.go.dev/github.com/anthropics/anthropic-sdk-go/v2#BetaOrganizationProviderGoogleProjectDataControlUpdateParams">BetaOrganizationProviderGoogleProjectDataControlUpdateParams</a>) (\*<a href="https://pkg.go.dev/github.com/anthropics/anthropic-sdk-go/v2">anthropic</a>.<a href="https://pkg.go.dev/github.com/anthropics/anthropic-sdk-go/v2#BetaGoogleManagedProjectDataControls">BetaGoogleManagedProjectDataControls</a>, <a href="https://pkg.go.dev/builtin#error">error</a>)</code>

### Users

Response Types:

- <a href="https://pkg.go.dev/github.com/anthropics/anthropic-sdk-go/v2">anthropic</a>.<a href="https://pkg.go.dev/github.com/anthropics/anthropic-sdk-go/v2#BetaCannotSignOutManagedMemberErrorDetails">BetaCannotSignOutManagedMemberErrorDetails</a>
- <a href="https://pkg.go.dev/github.com/anthropics/anthropic-sdk-go/v2">anthropic</a>.<a href="https://pkg.go.dev/github.com/anthropics/anthropic-sdk-go/v2#BetaCannotSignOutMembershipAdminErrorDetails">BetaCannotSignOutMembershipAdminErrorDetails</a>
- <a href="https://pkg.go.dev/github.com/anthropics/anthropic-sdk-go/v2">anthropic</a>.<a href="https://pkg.go.dev/github.com/anthropics/anthropic-sdk-go/v2#BetaCannotSignOutOwnerErrorDetails">BetaCannotSignOutOwnerErrorDetails</a>
- <a href="https://pkg.go.dev/github.com/anthropics/anthropic-sdk-go/v2">anthropic</a>.<a href="https://pkg.go.dev/github.com/anthropics/anthropic-sdk-go/v2#BetaCannotSignOutPrimaryOwnerErrorDetails">BetaCannotSignOutPrimaryOwnerErrorDetails</a>
- <a href="https://pkg.go.dev/github.com/anthropics/anthropic-sdk-go/v2">anthropic</a>.<a href="https://pkg.go.dev/github.com/anthropics/anthropic-sdk-go/v2#BetaCannotSignOutPrivilegedMemberErrorDetails">BetaCannotSignOutPrivilegedMemberErrorDetails</a>
- <a href="https://pkg.go.dev/github.com/anthropics/anthropic-sdk-go/v2">anthropic</a>.<a href="https://pkg.go.dev/github.com/anthropics/anthropic-sdk-go/v2#BetaCannotSignOutSelfErrorDetails">BetaCannotSignOutSelfErrorDetails</a>
- <a href="https://pkg.go.dev/github.com/anthropics/anthropic-sdk-go/v2">anthropic</a>.<a href="https://pkg.go.dev/github.com/anthropics/anthropic-sdk-go/v2#BetaOrganizationUser">BetaOrganizationUser</a>
- <a href="https://pkg.go.dev/github.com/anthropics/anthropic-sdk-go/v2">anthropic</a>.<a href="https://pkg.go.dev/github.com/anthropics/anthropic-sdk-go/v2#BetaOrganizationUserRemoveResponse">BetaOrganizationUserRemoveResponse</a>

Methods:

- <code title="get /v1/organizations/users/{user_id}">client.Beta.Organization.Users.<a href="https://pkg.go.dev/github.com/anthropics/anthropic-sdk-go/v2#BetaOrganizationUserService.Get">Get</a>(ctx <a href="https://pkg.go.dev/context">context</a>.<a href="https://pkg.go.dev/context#Context">Context</a>, userID <a href="https://pkg.go.dev/builtin#string">string</a>) (\*<a href="https://pkg.go.dev/github.com/anthropics/anthropic-sdk-go/v2">anthropic</a>.<a href="https://pkg.go.dev/github.com/anthropics/anthropic-sdk-go/v2#BetaOrganizationUser">BetaOrganizationUser</a>, <a href="https://pkg.go.dev/builtin#error">error</a>)</code>
- <code title="post /v1/organizations/users/{user_id}">client.Beta.Organization.Users.<a href="https://pkg.go.dev/github.com/anthropics/anthropic-sdk-go/v2#BetaOrganizationUserService.Update">Update</a>(ctx <a href="https://pkg.go.dev/context">context</a>.<a href="https://pkg.go.dev/context#Context">Context</a>, userID <a href="https://pkg.go.dev/builtin#string">string</a>, body <a href="https://pkg.go.dev/github.com/anthropics/anthropic-sdk-go/v2">anthropic</a>.<a href="https://pkg.go.dev/github.com/anthropics/anthropic-sdk-go/v2#BetaOrganizationUserUpdateParams">BetaOrganizationUserUpdateParams</a>) (\*<a href="https://pkg.go.dev/github.com/anthropics/anthropic-sdk-go/v2">anthropic</a>.<a href="https://pkg.go.dev/github.com/anthropics/anthropic-sdk-go/v2#BetaOrganizationUser">BetaOrganizationUser</a>, <a href="https://pkg.go.dev/builtin#error">error</a>)</code>
- <code title="get /v1/organizations/users">client.Beta.Organization.Users.<a href="https://pkg.go.dev/github.com/anthropics/anthropic-sdk-go/v2#BetaOrganizationUserService.List">List</a>(ctx <a href="https://pkg.go.dev/context">context</a>.<a href="https://pkg.go.dev/context#Context">Context</a>, query <a href="https://pkg.go.dev/github.com/anthropics/anthropic-sdk-go/v2">anthropic</a>.<a href="https://pkg.go.dev/github.com/anthropics/anthropic-sdk-go/v2#BetaOrganizationUserListParams">BetaOrganizationUserListParams</a>) (\*<a href="https://pkg.go.dev/github.com/anthropics/anthropic-sdk-go/v2/packages/pagination">pagination</a>.<a href="https://pkg.go.dev/github.com/anthropics/anthropic-sdk-go/v2/packages/pagination#Page">Page</a>[<a href="https://pkg.go.dev/github.com/anthropics/anthropic-sdk-go/v2">anthropic</a>.<a href="https://pkg.go.dev/github.com/anthropics/anthropic-sdk-go/v2#BetaOrganizationUser">BetaOrganizationUser</a>], <a href="https://pkg.go.dev/builtin#error">error</a>)</code>
- <code title="delete /v1/organizations/users/{user_id}">client.Beta.Organization.Users.<a href="https://pkg.go.dev/github.com/anthropics/anthropic-sdk-go/v2#BetaOrganizationUserService.Remove">Remove</a>(ctx <a href="https://pkg.go.dev/context">context</a>.<a href="https://pkg.go.dev/context#Context">Context</a>, userID <a href="https://pkg.go.dev/builtin#string">string</a>) (\*<a href="https://pkg.go.dev/github.com/anthropics/anthropic-sdk-go/v2">anthropic</a>.<a href="https://pkg.go.dev/github.com/anthropics/anthropic-sdk-go/v2#BetaOrganizationUserRemoveResponse">BetaOrganizationUserRemoveResponse</a>, <a href="https://pkg.go.dev/builtin#error">error</a>)</code>
- <code title="post /v1/organizations/users/{user_id}/sign_out">client.Beta.Organization.Users.<a href="https://pkg.go.dev/github.com/anthropics/anthropic-sdk-go/v2#BetaOrganizationUserService.SignOut">SignOut</a>(ctx <a href="https://pkg.go.dev/context">context</a>.<a href="https://pkg.go.dev/context#Context">Context</a>, userID <a href="https://pkg.go.dev/builtin#string">string</a>, body <a href="https://pkg.go.dev/github.com/anthropics/anthropic-sdk-go/v2">anthropic</a>.<a href="https://pkg.go.dev/github.com/anthropics/anthropic-sdk-go/v2#BetaOrganizationUserSignOutParams">BetaOrganizationUserSignOutParams</a>) (\*<a href="https://pkg.go.dev/github.com/anthropics/anthropic-sdk-go/v2">anthropic</a>.<a href="https://pkg.go.dev/github.com/anthropics/anthropic-sdk-go/v2#BetaOrganizationUser">BetaOrganizationUser</a>, <a href="https://pkg.go.dev/builtin#error">error</a>)</code>

### Workspaces

Params Types:

- <a href="https://pkg.go.dev/github.com/anthropics/anthropic-sdk-go/v2">anthropic</a>.<a href="https://pkg.go.dev/github.com/anthropics/anthropic-sdk-go/v2#BetaAllowedInferenceGeo">BetaAllowedInferenceGeo</a>
- <a href="https://pkg.go.dev/github.com/anthropics/anthropic-sdk-go/v2">anthropic</a>.<a href="https://pkg.go.dev/github.com/anthropics/anthropic-sdk-go/v2#BetaAnthropicHumanReviewParam">BetaAnthropicHumanReviewParam</a>
- <a href="https://pkg.go.dev/github.com/anthropics/anthropic-sdk-go/v2">anthropic</a>.<a href="https://pkg.go.dev/github.com/anthropics/anthropic-sdk-go/v2#BetaDataResidencyCreateConfigParam">BetaDataResidencyCreateConfigParam</a>
- <a href="https://pkg.go.dev/github.com/anthropics/anthropic-sdk-go/v2">anthropic</a>.<a href="https://pkg.go.dev/github.com/anthropics/anthropic-sdk-go/v2#BetaDataResidencyUpdateConfigParam">BetaDataResidencyUpdateConfigParam</a>
- <a href="https://pkg.go.dev/github.com/anthropics/anthropic-sdk-go/v2">anthropic</a>.<a href="https://pkg.go.dev/github.com/anthropics/anthropic-sdk-go/v2#BetaExternalStorageMemberParam">BetaExternalStorageMemberParam</a>
- <a href="https://pkg.go.dev/github.com/anthropics/anthropic-sdk-go/v2">anthropic</a>.<a href="https://pkg.go.dev/github.com/anthropics/anthropic-sdk-go/v2#BetaInferenceDataPrivacyCreateParam">BetaInferenceDataPrivacyCreateParam</a>
- <a href="https://pkg.go.dev/github.com/anthropics/anthropic-sdk-go/v2">anthropic</a>.<a href="https://pkg.go.dev/github.com/anthropics/anthropic-sdk-go/v2#BetaInferenceDataPrivacyUpdateParam">BetaInferenceDataPrivacyUpdateParam</a>
- <a href="https://pkg.go.dev/github.com/anthropics/anthropic-sdk-go/v2">anthropic</a>.<a href="https://pkg.go.dev/github.com/anthropics/anthropic-sdk-go/v2#BetaInternalStorageParam">BetaInternalStorageParam</a>
- <a href="https://pkg.go.dev/github.com/anthropics/anthropic-sdk-go/v2">anthropic</a>.<a href="https://pkg.go.dev/github.com/anthropics/anthropic-sdk-go/v2#BetaNoBillingWorkspaceRole">BetaNoBillingWorkspaceRole</a>
- <a href="https://pkg.go.dev/github.com/anthropics/anthropic-sdk-go/v2">anthropic</a>.<a href="https://pkg.go.dev/github.com/anthropics/anthropic-sdk-go/v2#BetaNoStorageParam">BetaNoStorageParam</a>
- <a href="https://pkg.go.dev/github.com/anthropics/anthropic-sdk-go/v2">anthropic</a>.<a href="https://pkg.go.dev/github.com/anthropics/anthropic-sdk-go/v2#BetaStorageMemberParamUnion">BetaStorageMemberParamUnion</a>
- <a href="https://pkg.go.dev/github.com/anthropics/anthropic-sdk-go/v2">anthropic</a>.<a href="https://pkg.go.dev/github.com/anthropics/anthropic-sdk-go/v2#BetaWorkspaceRole">BetaWorkspaceRole</a>

Response Types:

- <a href="https://pkg.go.dev/github.com/anthropics/anthropic-sdk-go/v2">anthropic</a>.<a href="https://pkg.go.dev/github.com/anthropics/anthropic-sdk-go/v2#BetaAllowedInferenceGeo">BetaAllowedInferenceGeo</a>
- <a href="https://pkg.go.dev/github.com/anthropics/anthropic-sdk-go/v2">anthropic</a>.<a href="https://pkg.go.dev/github.com/anthropics/anthropic-sdk-go/v2#BetaAnthropicHumanReview">BetaAnthropicHumanReview</a>
- <a href="https://pkg.go.dev/github.com/anthropics/anthropic-sdk-go/v2">anthropic</a>.<a href="https://pkg.go.dev/github.com/anthropics/anthropic-sdk-go/v2#BetaDataResidency">BetaDataResidency</a>
- <a href="https://pkg.go.dev/github.com/anthropics/anthropic-sdk-go/v2">anthropic</a>.<a href="https://pkg.go.dev/github.com/anthropics/anthropic-sdk-go/v2#BetaExternalStorageMember">BetaExternalStorageMember</a>
- <a href="https://pkg.go.dev/github.com/anthropics/anthropic-sdk-go/v2">anthropic</a>.<a href="https://pkg.go.dev/github.com/anthropics/anthropic-sdk-go/v2#BetaHumanReviewOnWithExternalStorageErrorDetails">BetaHumanReviewOnWithExternalStorageErrorDetails</a>
- <a href="https://pkg.go.dev/github.com/anthropics/anthropic-sdk-go/v2">anthropic</a>.<a href="https://pkg.go.dev/github.com/anthropics/anthropic-sdk-go/v2#BetaInferenceDataPrivacy">BetaInferenceDataPrivacy</a>
- <a href="https://pkg.go.dev/github.com/anthropics/anthropic-sdk-go/v2">anthropic</a>.<a href="https://pkg.go.dev/github.com/anthropics/anthropic-sdk-go/v2#BetaInternalStorage">BetaInternalStorage</a>
- <a href="https://pkg.go.dev/github.com/anthropics/anthropic-sdk-go/v2">anthropic</a>.<a href="https://pkg.go.dev/github.com/anthropics/anthropic-sdk-go/v2#BetaNoStorage">BetaNoStorage</a>
- <a href="https://pkg.go.dev/github.com/anthropics/anthropic-sdk-go/v2">anthropic</a>.<a href="https://pkg.go.dev/github.com/anthropics/anthropic-sdk-go/v2#BetaStorageMemberUnion">BetaStorageMemberUnion</a>
- <a href="https://pkg.go.dev/github.com/anthropics/anthropic-sdk-go/v2">anthropic</a>.<a href="https://pkg.go.dev/github.com/anthropics/anthropic-sdk-go/v2#BetaTranscriptsStorageRequiredErrorDetails">BetaTranscriptsStorageRequiredErrorDetails</a>
- <a href="https://pkg.go.dev/github.com/anthropics/anthropic-sdk-go/v2">anthropic</a>.<a href="https://pkg.go.dev/github.com/anthropics/anthropic-sdk-go/v2#BetaWorkspace">BetaWorkspace</a>
- <a href="https://pkg.go.dev/github.com/anthropics/anthropic-sdk-go/v2">anthropic</a>.<a href="https://pkg.go.dev/github.com/anthropics/anthropic-sdk-go/v2#BetaWorkspaceChangedConcurrentlyErrorDetails">BetaWorkspaceChangedConcurrentlyErrorDetails</a>
- <a href="https://pkg.go.dev/github.com/anthropics/anthropic-sdk-go/v2">anthropic</a>.<a href="https://pkg.go.dev/github.com/anthropics/anthropic-sdk-go/v2#BetaWorkspaceChangedConcurrentlyField">BetaWorkspaceChangedConcurrentlyField</a>
- <a href="https://pkg.go.dev/github.com/anthropics/anthropic-sdk-go/v2">anthropic</a>.<a href="https://pkg.go.dev/github.com/anthropics/anthropic-sdk-go/v2#BetaWorkspaceMember">BetaWorkspaceMember</a>
- <a href="https://pkg.go.dev/github.com/anthropics/anthropic-sdk-go/v2">anthropic</a>.<a href="https://pkg.go.dev/github.com/anthropics/anthropic-sdk-go/v2#BetaWorkspaceRole">BetaWorkspaceRole</a>

Methods:

- <code title="post /v1/organizations/workspaces">client.Beta.Organization.Workspaces.<a href="https://pkg.go.dev/github.com/anthropics/anthropic-sdk-go/v2#BetaOrganizationWorkspaceService.New">New</a>(ctx <a href="https://pkg.go.dev/context">context</a>.<a href="https://pkg.go.dev/context#Context">Context</a>, params <a href="https://pkg.go.dev/github.com/anthropics/anthropic-sdk-go/v2">anthropic</a>.<a href="https://pkg.go.dev/github.com/anthropics/anthropic-sdk-go/v2#BetaOrganizationWorkspaceNewParams">BetaOrganizationWorkspaceNewParams</a>) (\*<a href="https://pkg.go.dev/github.com/anthropics/anthropic-sdk-go/v2">anthropic</a>.<a href="https://pkg.go.dev/github.com/anthropics/anthropic-sdk-go/v2#BetaWorkspace">BetaWorkspace</a>, <a href="https://pkg.go.dev/builtin#error">error</a>)</code>
- <code title="get /v1/organizations/workspaces/{workspace_id}">client.Beta.Organization.Workspaces.<a href="https://pkg.go.dev/github.com/anthropics/anthropic-sdk-go/v2#BetaOrganizationWorkspaceService.Get">Get</a>(ctx <a href="https://pkg.go.dev/context">context</a>.<a href="https://pkg.go.dev/context#Context">Context</a>, workspaceID <a href="https://pkg.go.dev/builtin#string">string</a>, query <a href="https://pkg.go.dev/github.com/anthropics/anthropic-sdk-go/v2">anthropic</a>.<a href="https://pkg.go.dev/github.com/anthropics/anthropic-sdk-go/v2#BetaOrganizationWorkspaceGetParams">BetaOrganizationWorkspaceGetParams</a>) (\*<a href="https://pkg.go.dev/github.com/anthropics/anthropic-sdk-go/v2">anthropic</a>.<a href="https://pkg.go.dev/github.com/anthropics/anthropic-sdk-go/v2#BetaWorkspace">BetaWorkspace</a>, <a href="https://pkg.go.dev/builtin#error">error</a>)</code>
- <code title="post /v1/organizations/workspaces/{workspace_id}">client.Beta.Organization.Workspaces.<a href="https://pkg.go.dev/github.com/anthropics/anthropic-sdk-go/v2#BetaOrganizationWorkspaceService.Update">Update</a>(ctx <a href="https://pkg.go.dev/context">context</a>.<a href="https://pkg.go.dev/context#Context">Context</a>, workspaceID <a href="https://pkg.go.dev/builtin#string">string</a>, params <a href="https://pkg.go.dev/github.com/anthropics/anthropic-sdk-go/v2">anthropic</a>.<a href="https://pkg.go.dev/github.com/anthropics/anthropic-sdk-go/v2#BetaOrganizationWorkspaceUpdateParams">BetaOrganizationWorkspaceUpdateParams</a>) (\*<a href="https://pkg.go.dev/github.com/anthropics/anthropic-sdk-go/v2">anthropic</a>.<a href="https://pkg.go.dev/github.com/anthropics/anthropic-sdk-go/v2#BetaWorkspace">BetaWorkspace</a>, <a href="https://pkg.go.dev/builtin#error">error</a>)</code>
- <code title="get /v1/organizations/workspaces">client.Beta.Organization.Workspaces.<a href="https://pkg.go.dev/github.com/anthropics/anthropic-sdk-go/v2#BetaOrganizationWorkspaceService.List">List</a>(ctx <a href="https://pkg.go.dev/context">context</a>.<a href="https://pkg.go.dev/context#Context">Context</a>, params <a href="https://pkg.go.dev/github.com/anthropics/anthropic-sdk-go/v2">anthropic</a>.<a href="https://pkg.go.dev/github.com/anthropics/anthropic-sdk-go/v2#BetaOrganizationWorkspaceListParams">BetaOrganizationWorkspaceListParams</a>) (\*<a href="https://pkg.go.dev/github.com/anthropics/anthropic-sdk-go/v2/packages/pagination">pagination</a>.<a href="https://pkg.go.dev/github.com/anthropics/anthropic-sdk-go/v2/packages/pagination#Page">Page</a>[<a href="https://pkg.go.dev/github.com/anthropics/anthropic-sdk-go/v2">anthropic</a>.<a href="https://pkg.go.dev/github.com/anthropics/anthropic-sdk-go/v2#BetaWorkspace">BetaWorkspace</a>], <a href="https://pkg.go.dev/builtin#error">error</a>)</code>
- <code title="post /v1/organizations/workspaces/{workspace_id}/archive">client.Beta.Organization.Workspaces.<a href="https://pkg.go.dev/github.com/anthropics/anthropic-sdk-go/v2#BetaOrganizationWorkspaceService.Archive">Archive</a>(ctx <a href="https://pkg.go.dev/context">context</a>.<a href="https://pkg.go.dev/context#Context">Context</a>, workspaceID <a href="https://pkg.go.dev/builtin#string">string</a>, body <a href="https://pkg.go.dev/github.com/anthropics/anthropic-sdk-go/v2">anthropic</a>.<a href="https://pkg.go.dev/github.com/anthropics/anthropic-sdk-go/v2#BetaOrganizationWorkspaceArchiveParams">BetaOrganizationWorkspaceArchiveParams</a>) (\*<a href="https://pkg.go.dev/github.com/anthropics/anthropic-sdk-go/v2">anthropic</a>.<a href="https://pkg.go.dev/github.com/anthropics/anthropic-sdk-go/v2#BetaWorkspace">BetaWorkspace</a>, <a href="https://pkg.go.dev/builtin#error">error</a>)</code>

#### RateLimits

Params Types:

- <a href="https://pkg.go.dev/github.com/anthropics/anthropic-sdk-go/v2">anthropic</a>.<a href="https://pkg.go.dev/github.com/anthropics/anthropic-sdk-go/v2#BetaWorkspaceRateLimitType">BetaWorkspaceRateLimitType</a>
- <a href="https://pkg.go.dev/github.com/anthropics/anthropic-sdk-go/v2">anthropic</a>.<a href="https://pkg.go.dev/github.com/anthropics/anthropic-sdk-go/v2#BetaWorkspaceRateLimitUpdateValueParam">BetaWorkspaceRateLimitUpdateValueParam</a>

Response Types:

- <a href="https://pkg.go.dev/github.com/anthropics/anthropic-sdk-go/v2">anthropic</a>.<a href="https://pkg.go.dev/github.com/anthropics/anthropic-sdk-go/v2#BetaWorkspaceRateLimit">BetaWorkspaceRateLimit</a>
- <a href="https://pkg.go.dev/github.com/anthropics/anthropic-sdk-go/v2">anthropic</a>.<a href="https://pkg.go.dev/github.com/anthropics/anthropic-sdk-go/v2#BetaWorkspaceRateLimitOrganizationSource">BetaWorkspaceRateLimitOrganizationSource</a>
- <a href="https://pkg.go.dev/github.com/anthropics/anthropic-sdk-go/v2">anthropic</a>.<a href="https://pkg.go.dev/github.com/anthropics/anthropic-sdk-go/v2#BetaWorkspaceRateLimitValue">BetaWorkspaceRateLimitValue</a>
- <a href="https://pkg.go.dev/github.com/anthropics/anthropic-sdk-go/v2">anthropic</a>.<a href="https://pkg.go.dev/github.com/anthropics/anthropic-sdk-go/v2#BetaWorkspaceRateLimitWorkspaceSource">BetaWorkspaceRateLimitWorkspaceSource</a>

Methods:

- <code title="post /v1/organizations/workspaces/{workspace_id}/rate_limits/{rate_limit_id}">client.Beta.Organization.Workspaces.RateLimits.<a href="https://pkg.go.dev/github.com/anthropics/anthropic-sdk-go/v2#BetaOrganizationWorkspaceRateLimitService.Update">Update</a>(ctx <a href="https://pkg.go.dev/context">context</a>.<a href="https://pkg.go.dev/context#Context">Context</a>, rateLimitID <a href="https://pkg.go.dev/builtin#string">string</a>, params <a href="https://pkg.go.dev/github.com/anthropics/anthropic-sdk-go/v2">anthropic</a>.<a href="https://pkg.go.dev/github.com/anthropics/anthropic-sdk-go/v2#BetaOrganizationWorkspaceRateLimitUpdateParams">BetaOrganizationWorkspaceRateLimitUpdateParams</a>) (\*<a href="https://pkg.go.dev/github.com/anthropics/anthropic-sdk-go/v2">anthropic</a>.<a href="https://pkg.go.dev/github.com/anthropics/anthropic-sdk-go/v2#BetaWorkspaceRateLimit">BetaWorkspaceRateLimit</a>, <a href="https://pkg.go.dev/builtin#error">error</a>)</code>
- <code title="get /v1/organizations/workspaces/{workspace_id}/rate_limits">client.Beta.Organization.Workspaces.RateLimits.<a href="https://pkg.go.dev/github.com/anthropics/anthropic-sdk-go/v2#BetaOrganizationWorkspaceRateLimitService.List">List</a>(ctx <a href="https://pkg.go.dev/context">context</a>.<a href="https://pkg.go.dev/context#Context">Context</a>, workspaceID <a href="https://pkg.go.dev/builtin#string">string</a>, query <a href="https://pkg.go.dev/github.com/anthropics/anthropic-sdk-go/v2">anthropic</a>.<a href="https://pkg.go.dev/github.com/anthropics/anthropic-sdk-go/v2#BetaOrganizationWorkspaceRateLimitListParams">BetaOrganizationWorkspaceRateLimitListParams</a>) (\*<a href="https://pkg.go.dev/github.com/anthropics/anthropic-sdk-go/v2/packages/pagination">pagination</a>.<a href="https://pkg.go.dev/github.com/anthropics/anthropic-sdk-go/v2/packages/pagination#PageCursor">PageCursor</a>[<a href="https://pkg.go.dev/github.com/anthropics/anthropic-sdk-go/v2">anthropic</a>.<a href="https://pkg.go.dev/github.com/anthropics/anthropic-sdk-go/v2#BetaWorkspaceRateLimit">BetaWorkspaceRateLimit</a>], <a href="https://pkg.go.dev/builtin#error">error</a>)</code>

#### Members

Response Types:

- <a href="https://pkg.go.dev/github.com/anthropics/anthropic-sdk-go/v2">anthropic</a>.<a href="https://pkg.go.dev/github.com/anthropics/anthropic-sdk-go/v2#BetaOrganizationWorkspaceMemberRemoveResponse">BetaOrganizationWorkspaceMemberRemoveResponse</a>

Methods:

- <code title="get /v1/organizations/workspaces/{workspace_id}/members/{user_id}">client.Beta.Organization.Workspaces.Members.<a href="https://pkg.go.dev/github.com/anthropics/anthropic-sdk-go/v2#BetaOrganizationWorkspaceMemberService.Get">Get</a>(ctx <a href="https://pkg.go.dev/context">context</a>.<a href="https://pkg.go.dev/context#Context">Context</a>, userID <a href="https://pkg.go.dev/builtin#string">string</a>, query <a href="https://pkg.go.dev/github.com/anthropics/anthropic-sdk-go/v2">anthropic</a>.<a href="https://pkg.go.dev/github.com/anthropics/anthropic-sdk-go/v2#BetaOrganizationWorkspaceMemberGetParams">BetaOrganizationWorkspaceMemberGetParams</a>) (\*<a href="https://pkg.go.dev/github.com/anthropics/anthropic-sdk-go/v2">anthropic</a>.<a href="https://pkg.go.dev/github.com/anthropics/anthropic-sdk-go/v2#BetaWorkspaceMember">BetaWorkspaceMember</a>, <a href="https://pkg.go.dev/builtin#error">error</a>)</code>
- <code title="post /v1/organizations/workspaces/{workspace_id}/members/{user_id}">client.Beta.Organization.Workspaces.Members.<a href="https://pkg.go.dev/github.com/anthropics/anthropic-sdk-go/v2#BetaOrganizationWorkspaceMemberService.Update">Update</a>(ctx <a href="https://pkg.go.dev/context">context</a>.<a href="https://pkg.go.dev/context#Context">Context</a>, userID <a href="https://pkg.go.dev/builtin#string">string</a>, params <a href="https://pkg.go.dev/github.com/anthropics/anthropic-sdk-go/v2">anthropic</a>.<a href="https://pkg.go.dev/github.com/anthropics/anthropic-sdk-go/v2#BetaOrganizationWorkspaceMemberUpdateParams">BetaOrganizationWorkspaceMemberUpdateParams</a>) (\*<a href="https://pkg.go.dev/github.com/anthropics/anthropic-sdk-go/v2">anthropic</a>.<a href="https://pkg.go.dev/github.com/anthropics/anthropic-sdk-go/v2#BetaWorkspaceMember">BetaWorkspaceMember</a>, <a href="https://pkg.go.dev/builtin#error">error</a>)</code>
- <code title="get /v1/organizations/workspaces/{workspace_id}/members">client.Beta.Organization.Workspaces.Members.<a href="https://pkg.go.dev/github.com/anthropics/anthropic-sdk-go/v2#BetaOrganizationWorkspaceMemberService.List">List</a>(ctx <a href="https://pkg.go.dev/context">context</a>.<a href="https://pkg.go.dev/context#Context">Context</a>, workspaceID <a href="https://pkg.go.dev/builtin#string">string</a>, query <a href="https://pkg.go.dev/github.com/anthropics/anthropic-sdk-go/v2">anthropic</a>.<a href="https://pkg.go.dev/github.com/anthropics/anthropic-sdk-go/v2#BetaOrganizationWorkspaceMemberListParams">BetaOrganizationWorkspaceMemberListParams</a>) (\*<a href="https://pkg.go.dev/github.com/anthropics/anthropic-sdk-go/v2/packages/pagination">pagination</a>.<a href="https://pkg.go.dev/github.com/anthropics/anthropic-sdk-go/v2/packages/pagination#Page">Page</a>[<a href="https://pkg.go.dev/github.com/anthropics/anthropic-sdk-go/v2">anthropic</a>.<a href="https://pkg.go.dev/github.com/anthropics/anthropic-sdk-go/v2#BetaWorkspaceMember">BetaWorkspaceMember</a>], <a href="https://pkg.go.dev/builtin#error">error</a>)</code>
- <code title="post /v1/organizations/workspaces/{workspace_id}/members">client.Beta.Organization.Workspaces.Members.<a href="https://pkg.go.dev/github.com/anthropics/anthropic-sdk-go/v2#BetaOrganizationWorkspaceMemberService.Add">Add</a>(ctx <a href="https://pkg.go.dev/context">context</a>.<a href="https://pkg.go.dev/context#Context">Context</a>, workspaceID <a href="https://pkg.go.dev/builtin#string">string</a>, body <a href="https://pkg.go.dev/github.com/anthropics/anthropic-sdk-go/v2">anthropic</a>.<a href="https://pkg.go.dev/github.com/anthropics/anthropic-sdk-go/v2#BetaOrganizationWorkspaceMemberAddParams">BetaOrganizationWorkspaceMemberAddParams</a>) (\*<a href="https://pkg.go.dev/github.com/anthropics/anthropic-sdk-go/v2">anthropic</a>.<a href="https://pkg.go.dev/github.com/anthropics/anthropic-sdk-go/v2#BetaWorkspaceMember">BetaWorkspaceMember</a>, <a href="https://pkg.go.dev/builtin#error">error</a>)</code>
- <code title="delete /v1/organizations/workspaces/{workspace_id}/members/{user_id}">client.Beta.Organization.Workspaces.Members.<a href="https://pkg.go.dev/github.com/anthropics/anthropic-sdk-go/v2#BetaOrganizationWorkspaceMemberService.Remove">Remove</a>(ctx <a href="https://pkg.go.dev/context">context</a>.<a href="https://pkg.go.dev/context#Context">Context</a>, userID <a href="https://pkg.go.dev/builtin#string">string</a>, body <a href="https://pkg.go.dev/github.com/anthropics/anthropic-sdk-go/v2">anthropic</a>.<a href="https://pkg.go.dev/github.com/anthropics/anthropic-sdk-go/v2#BetaOrganizationWorkspaceMemberRemoveParams">BetaOrganizationWorkspaceMemberRemoveParams</a>) (\*<a href="https://pkg.go.dev/github.com/anthropics/anthropic-sdk-go/v2">anthropic</a>.<a href="https://pkg.go.dev/github.com/anthropics/anthropic-sdk-go/v2#BetaOrganizationWorkspaceMemberRemoveResponse">BetaOrganizationWorkspaceMemberRemoveResponse</a>, <a href="https://pkg.go.dev/builtin#error">error</a>)</code>

#### ServiceAccounts

Response Types:

- <a href="https://pkg.go.dev/github.com/anthropics/anthropic-sdk-go/v2">anthropic</a>.<a href="https://pkg.go.dev/github.com/anthropics/anthropic-sdk-go/v2#BetaOrganizationWorkspaceServiceAccountRemoveResponse">BetaOrganizationWorkspaceServiceAccountRemoveResponse</a>

Methods:

- <code title="get /v1/organizations/workspaces/{workspace_id}/service_accounts/{service_account_id}">client.Beta.Organization.Workspaces.ServiceAccounts.<a href="https://pkg.go.dev/github.com/anthropics/anthropic-sdk-go/v2#BetaOrganizationWorkspaceServiceAccountService.Get">Get</a>(ctx <a href="https://pkg.go.dev/context">context</a>.<a href="https://pkg.go.dev/context#Context">Context</a>, serviceAccountID <a href="https://pkg.go.dev/builtin#string">string</a>, params <a href="https://pkg.go.dev/github.com/anthropics/anthropic-sdk-go/v2">anthropic</a>.<a href="https://pkg.go.dev/github.com/anthropics/anthropic-sdk-go/v2#BetaOrganizationWorkspaceServiceAccountGetParams">BetaOrganizationWorkspaceServiceAccountGetParams</a>) (\*<a href="https://pkg.go.dev/github.com/anthropics/anthropic-sdk-go/v2">anthropic</a>.<a href="https://pkg.go.dev/github.com/anthropics/anthropic-sdk-go/v2#BetaServiceAccountWorkspaceMember">BetaServiceAccountWorkspaceMember</a>, <a href="https://pkg.go.dev/builtin#error">error</a>)</code>
- <code title="post /v1/organizations/workspaces/{workspace_id}/service_accounts/{service_account_id}">client.Beta.Organization.Workspaces.ServiceAccounts.<a href="https://pkg.go.dev/github.com/anthropics/anthropic-sdk-go/v2#BetaOrganizationWorkspaceServiceAccountService.Update">Update</a>(ctx <a href="https://pkg.go.dev/context">context</a>.<a href="https://pkg.go.dev/context#Context">Context</a>, serviceAccountID <a href="https://pkg.go.dev/builtin#string">string</a>, params <a href="https://pkg.go.dev/github.com/anthropics/anthropic-sdk-go/v2">anthropic</a>.<a href="https://pkg.go.dev/github.com/anthropics/anthropic-sdk-go/v2#BetaOrganizationWorkspaceServiceAccountUpdateParams">BetaOrganizationWorkspaceServiceAccountUpdateParams</a>) (\*<a href="https://pkg.go.dev/github.com/anthropics/anthropic-sdk-go/v2">anthropic</a>.<a href="https://pkg.go.dev/github.com/anthropics/anthropic-sdk-go/v2#BetaServiceAccountWorkspaceMember">BetaServiceAccountWorkspaceMember</a>, <a href="https://pkg.go.dev/builtin#error">error</a>)</code>
- <code title="get /v1/organizations/workspaces/{workspace_id}/service_accounts">client.Beta.Organization.Workspaces.ServiceAccounts.<a href="https://pkg.go.dev/github.com/anthropics/anthropic-sdk-go/v2#BetaOrganizationWorkspaceServiceAccountService.List">List</a>(ctx <a href="https://pkg.go.dev/context">context</a>.<a href="https://pkg.go.dev/context#Context">Context</a>, workspaceID <a href="https://pkg.go.dev/builtin#string">string</a>, params <a href="https://pkg.go.dev/github.com/anthropics/anthropic-sdk-go/v2">anthropic</a>.<a href="https://pkg.go.dev/github.com/anthropics/anthropic-sdk-go/v2#BetaOrganizationWorkspaceServiceAccountListParams">BetaOrganizationWorkspaceServiceAccountListParams</a>) (\*<a href="https://pkg.go.dev/github.com/anthropics/anthropic-sdk-go/v2/packages/pagination">pagination</a>.<a href="https://pkg.go.dev/github.com/anthropics/anthropic-sdk-go/v2/packages/pagination#PageCursor">PageCursor</a>[<a href="https://pkg.go.dev/github.com/anthropics/anthropic-sdk-go/v2">anthropic</a>.<a href="https://pkg.go.dev/github.com/anthropics/anthropic-sdk-go/v2#BetaServiceAccountWorkspaceMember">BetaServiceAccountWorkspaceMember</a>], <a href="https://pkg.go.dev/builtin#error">error</a>)</code>
- <code title="post /v1/organizations/workspaces/{workspace_id}/service_accounts">client.Beta.Organization.Workspaces.ServiceAccounts.<a href="https://pkg.go.dev/github.com/anthropics/anthropic-sdk-go/v2#BetaOrganizationWorkspaceServiceAccountService.Add">Add</a>(ctx <a href="https://pkg.go.dev/context">context</a>.<a href="https://pkg.go.dev/context#Context">Context</a>, workspaceID <a href="https://pkg.go.dev/builtin#string">string</a>, params <a href="https://pkg.go.dev/github.com/anthropics/anthropic-sdk-go/v2">anthropic</a>.<a href="https://pkg.go.dev/github.com/anthropics/anthropic-sdk-go/v2#BetaOrganizationWorkspaceServiceAccountAddParams">BetaOrganizationWorkspaceServiceAccountAddParams</a>) (\*<a href="https://pkg.go.dev/github.com/anthropics/anthropic-sdk-go/v2">anthropic</a>.<a href="https://pkg.go.dev/github.com/anthropics/anthropic-sdk-go/v2#BetaServiceAccountWorkspaceMember">BetaServiceAccountWorkspaceMember</a>, <a href="https://pkg.go.dev/builtin#error">error</a>)</code>
- <code title="delete /v1/organizations/workspaces/{workspace_id}/service_accounts/{service_account_id}">client.Beta.Organization.Workspaces.ServiceAccounts.<a href="https://pkg.go.dev/github.com/anthropics/anthropic-sdk-go/v2#BetaOrganizationWorkspaceServiceAccountService.Remove">Remove</a>(ctx <a href="https://pkg.go.dev/context">context</a>.<a href="https://pkg.go.dev/context#Context">Context</a>, serviceAccountID <a href="https://pkg.go.dev/builtin#string">string</a>, params <a href="https://pkg.go.dev/github.com/anthropics/anthropic-sdk-go/v2">anthropic</a>.<a href="https://pkg.go.dev/github.com/anthropics/anthropic-sdk-go/v2#BetaOrganizationWorkspaceServiceAccountRemoveParams">BetaOrganizationWorkspaceServiceAccountRemoveParams</a>) (\*<a href="https://pkg.go.dev/github.com/anthropics/anthropic-sdk-go/v2">anthropic</a>.<a href="https://pkg.go.dev/github.com/anthropics/anthropic-sdk-go/v2#BetaOrganizationWorkspaceServiceAccountRemoveResponse">BetaOrganizationWorkspaceServiceAccountRemoveResponse</a>, <a href="https://pkg.go.dev/builtin#error">error</a>)</code>

### RateLimits

Response Types:

- <a href="https://pkg.go.dev/github.com/anthropics/anthropic-sdk-go/v2">anthropic</a>.<a href="https://pkg.go.dev/github.com/anthropics/anthropic-sdk-go/v2#BetaOrganizationRateLimit">BetaOrganizationRateLimit</a>
- <a href="https://pkg.go.dev/github.com/anthropics/anthropic-sdk-go/v2">anthropic</a>.<a href="https://pkg.go.dev/github.com/anthropics/anthropic-sdk-go/v2#BetaOrganizationRateLimitBatchGroup">BetaOrganizationRateLimitBatchGroup</a>
- <a href="https://pkg.go.dev/github.com/anthropics/anthropic-sdk-go/v2">anthropic</a>.<a href="https://pkg.go.dev/github.com/anthropics/anthropic-sdk-go/v2#BetaOrganizationRateLimitFilesGroup">BetaOrganizationRateLimitFilesGroup</a>
- <a href="https://pkg.go.dev/github.com/anthropics/anthropic-sdk-go/v2">anthropic</a>.<a href="https://pkg.go.dev/github.com/anthropics/anthropic-sdk-go/v2#BetaOrganizationRateLimitModelGroup">BetaOrganizationRateLimitModelGroup</a>
- <a href="https://pkg.go.dev/github.com/anthropics/anthropic-sdk-go/v2">anthropic</a>.<a href="https://pkg.go.dev/github.com/anthropics/anthropic-sdk-go/v2#BetaOrganizationRateLimitSkillsGroup">BetaOrganizationRateLimitSkillsGroup</a>
- <a href="https://pkg.go.dev/github.com/anthropics/anthropic-sdk-go/v2">anthropic</a>.<a href="https://pkg.go.dev/github.com/anthropics/anthropic-sdk-go/v2#BetaOrganizationRateLimitTokenCountGroup">BetaOrganizationRateLimitTokenCountGroup</a>
- <a href="https://pkg.go.dev/github.com/anthropics/anthropic-sdk-go/v2">anthropic</a>.<a href="https://pkg.go.dev/github.com/anthropics/anthropic-sdk-go/v2#BetaOrganizationRateLimitValue">BetaOrganizationRateLimitValue</a>
- <a href="https://pkg.go.dev/github.com/anthropics/anthropic-sdk-go/v2">anthropic</a>.<a href="https://pkg.go.dev/github.com/anthropics/anthropic-sdk-go/v2#BetaOrganizationRateLimitWebSearchGroup">BetaOrganizationRateLimitWebSearchGroup</a>

Methods:

- <code title="get /v1/organizations/rate_limits">client.Beta.Organization.RateLimits.<a href="https://pkg.go.dev/github.com/anthropics/anthropic-sdk-go/v2#BetaOrganizationRateLimitService.List">List</a>(ctx <a href="https://pkg.go.dev/context">context</a>.<a href="https://pkg.go.dev/context#Context">Context</a>, query <a href="https://pkg.go.dev/github.com/anthropics/anthropic-sdk-go/v2">anthropic</a>.<a href="https://pkg.go.dev/github.com/anthropics/anthropic-sdk-go/v2#BetaOrganizationRateLimitListParams">BetaOrganizationRateLimitListParams</a>) (\*<a href="https://pkg.go.dev/github.com/anthropics/anthropic-sdk-go/v2/packages/pagination">pagination</a>.<a href="https://pkg.go.dev/github.com/anthropics/anthropic-sdk-go/v2/packages/pagination#PageCursor">PageCursor</a>[<a href="https://pkg.go.dev/github.com/anthropics/anthropic-sdk-go/v2">anthropic</a>.<a href="https://pkg.go.dev/github.com/anthropics/anthropic-sdk-go/v2#BetaOrganizationRateLimit">BetaOrganizationRateLimit</a>], <a href="https://pkg.go.dev/builtin#error">error</a>)</code>

### ComplianceSettings

Params Types:

- <a href="https://pkg.go.dev/github.com/anthropics/anthropic-sdk-go/v2">anthropic</a>.<a href="https://pkg.go.dev/github.com/anthropics/anthropic-sdk-go/v2#BetaComplianceSettingsStateDisabledParam">BetaComplianceSettingsStateDisabledParam</a>
- <a href="https://pkg.go.dev/github.com/anthropics/anthropic-sdk-go/v2">anthropic</a>.<a href="https://pkg.go.dev/github.com/anthropics/anthropic-sdk-go/v2#BetaComplianceSettingsStateEnabledParam">BetaComplianceSettingsStateEnabledParam</a>
- <a href="https://pkg.go.dev/github.com/anthropics/anthropic-sdk-go/v2">anthropic</a>.<a href="https://pkg.go.dev/github.com/anthropics/anthropic-sdk-go/v2#BetaComplianceSettingsStateParamUnion">BetaComplianceSettingsStateParamUnion</a>

Response Types:

- <a href="https://pkg.go.dev/github.com/anthropics/anthropic-sdk-go/v2">anthropic</a>.<a href="https://pkg.go.dev/github.com/anthropics/anthropic-sdk-go/v2#BetaAccessTransparency">BetaAccessTransparency</a>
- <a href="https://pkg.go.dev/github.com/anthropics/anthropic-sdk-go/v2">anthropic</a>.<a href="https://pkg.go.dev/github.com/anthropics/anthropic-sdk-go/v2#BetaComplianceSettings">BetaComplianceSettings</a>
- <a href="https://pkg.go.dev/github.com/anthropics/anthropic-sdk-go/v2">anthropic</a>.<a href="https://pkg.go.dev/github.com/anthropics/anthropic-sdk-go/v2#BetaComplianceSettingsStateUnion">BetaComplianceSettingsStateUnion</a>
- <a href="https://pkg.go.dev/github.com/anthropics/anthropic-sdk-go/v2">anthropic</a>.<a href="https://pkg.go.dev/github.com/anthropics/anthropic-sdk-go/v2#BetaComplianceSettingsStateDisabled">BetaComplianceSettingsStateDisabled</a>
- <a href="https://pkg.go.dev/github.com/anthropics/anthropic-sdk-go/v2">anthropic</a>.<a href="https://pkg.go.dev/github.com/anthropics/anthropic-sdk-go/v2#BetaComplianceSettingsStateEnabled">BetaComplianceSettingsStateEnabled</a>

Methods:

- <code title="get /v1/organizations/compliance_settings">client.Beta.Organization.ComplianceSettings.<a href="https://pkg.go.dev/github.com/anthropics/anthropic-sdk-go/v2#BetaOrganizationComplianceSettingService.Get">Get</a>(ctx <a href="https://pkg.go.dev/context">context</a>.<a href="https://pkg.go.dev/context#Context">Context</a>, query <a href="https://pkg.go.dev/github.com/anthropics/anthropic-sdk-go/v2">anthropic</a>.<a href="https://pkg.go.dev/github.com/anthropics/anthropic-sdk-go/v2#BetaOrganizationComplianceSettingGetParams">BetaOrganizationComplianceSettingGetParams</a>) (\*<a href="https://pkg.go.dev/github.com/anthropics/anthropic-sdk-go/v2">anthropic</a>.<a href="https://pkg.go.dev/github.com/anthropics/anthropic-sdk-go/v2#BetaComplianceSettings">BetaComplianceSettings</a>, <a href="https://pkg.go.dev/builtin#error">error</a>)</code>
- <code title="post /v1/organizations/compliance_settings">client.Beta.Organization.ComplianceSettings.<a href="https://pkg.go.dev/github.com/anthropics/anthropic-sdk-go/v2#BetaOrganizationComplianceSettingService.Update">Update</a>(ctx <a href="https://pkg.go.dev/context">context</a>.<a href="https://pkg.go.dev/context#Context">Context</a>, params <a href="https://pkg.go.dev/github.com/anthropics/anthropic-sdk-go/v2">anthropic</a>.<a href="https://pkg.go.dev/github.com/anthropics/anthropic-sdk-go/v2#BetaOrganizationComplianceSettingUpdateParams">BetaOrganizationComplianceSettingUpdateParams</a>) (\*<a href="https://pkg.go.dev/github.com/anthropics/anthropic-sdk-go/v2">anthropic</a>.<a href="https://pkg.go.dev/github.com/anthropics/anthropic-sdk-go/v2#BetaComplianceSettings">BetaComplianceSettings</a>, <a href="https://pkg.go.dev/builtin#error">error</a>)</code>

### IPAllowlist

Response Types:

- <a href="https://pkg.go.dev/github.com/anthropics/anthropic-sdk-go/v2">anthropic</a>.<a href="https://pkg.go.dev/github.com/anthropics/anthropic-sdk-go/v2#BetaIPAllowlist">BetaIPAllowlist</a>
- <a href="https://pkg.go.dev/github.com/anthropics/anthropic-sdk-go/v2">anthropic</a>.<a href="https://pkg.go.dev/github.com/anthropics/anthropic-sdk-go/v2#BetaIPAllowlistAdminAccessUnion">BetaIPAllowlistAdminAccessUnion</a>
- <a href="https://pkg.go.dev/github.com/anthropics/anthropic-sdk-go/v2">anthropic</a>.<a href="https://pkg.go.dev/github.com/anthropics/anthropic-sdk-go/v2#BetaIPAllowlistAdminAccessAnyAddress">BetaIPAllowlistAdminAccessAnyAddress</a>
- <a href="https://pkg.go.dev/github.com/anthropics/anthropic-sdk-go/v2">anthropic</a>.<a href="https://pkg.go.dev/github.com/anthropics/anthropic-sdk-go/v2#BetaIPAllowlistAdminAccessListedAddressesOnly">BetaIPAllowlistAdminAccessListedAddressesOnly</a>
- <a href="https://pkg.go.dev/github.com/anthropics/anthropic-sdk-go/v2">anthropic</a>.<a href="https://pkg.go.dev/github.com/anthropics/anthropic-sdk-go/v2#BetaIPAllowlistBusyErrorDetails">BetaIPAllowlistBusyErrorDetails</a>
- <a href="https://pkg.go.dev/github.com/anthropics/anthropic-sdk-go/v2">anthropic</a>.<a href="https://pkg.go.dev/github.com/anthropics/anthropic-sdk-go/v2#BetaIPAllowlistCannotRemoveLastRangeErrorDetails">BetaIPAllowlistCannotRemoveLastRangeErrorDetails</a>
- <a href="https://pkg.go.dev/github.com/anthropics/anthropic-sdk-go/v2">anthropic</a>.<a href="https://pkg.go.dev/github.com/anthropics/anthropic-sdk-go/v2#BetaIPAllowlistChangesDisabledErrorDetails">BetaIPAllowlistChangesDisabledErrorDetails</a>
- <a href="https://pkg.go.dev/github.com/anthropics/anthropic-sdk-go/v2">anthropic</a>.<a href="https://pkg.go.dev/github.com/anthropics/anthropic-sdk-go/v2#BetaIPAllowlistDuplicateRangeErrorDetails">BetaIPAllowlistDuplicateRangeErrorDetails</a>
- <a href="https://pkg.go.dev/github.com/anthropics/anthropic-sdk-go/v2">anthropic</a>.<a href="https://pkg.go.dev/github.com/anthropics/anthropic-sdk-go/v2#BetaIPAllowlistEnforcementUnion">BetaIPAllowlistEnforcementUnion</a>
- <a href="https://pkg.go.dev/github.com/anthropics/anthropic-sdk-go/v2">anthropic</a>.<a href="https://pkg.go.dev/github.com/anthropics/anthropic-sdk-go/v2#BetaIPAllowlistEnforcementDisabled">BetaIPAllowlistEnforcementDisabled</a>
- <a href="https://pkg.go.dev/github.com/anthropics/anthropic-sdk-go/v2">anthropic</a>.<a href="https://pkg.go.dev/github.com/anthropics/anthropic-sdk-go/v2#BetaIPAllowlistEnforcementEnabled">BetaIPAllowlistEnforcementEnabled</a>
- <a href="https://pkg.go.dev/github.com/anthropics/anthropic-sdk-go/v2">anthropic</a>.<a href="https://pkg.go.dev/github.com/anthropics/anthropic-sdk-go/v2#BetaIPAllowlistRangeTooBroadErrorDetails">BetaIPAllowlistRangeTooBroadErrorDetails</a>
- <a href="https://pkg.go.dev/github.com/anthropics/anthropic-sdk-go/v2">anthropic</a>.<a href="https://pkg.go.dev/github.com/anthropics/anthropic-sdk-go/v2#BetaIPAllowlistTooManyChangesErrorDetails">BetaIPAllowlistTooManyChangesErrorDetails</a>
- <a href="https://pkg.go.dev/github.com/anthropics/anthropic-sdk-go/v2">anthropic</a>.<a href="https://pkg.go.dev/github.com/anthropics/anthropic-sdk-go/v2#BetaIPAllowlistTooManyRangesErrorDetails">BetaIPAllowlistTooManyRangesErrorDetails</a>
- <a href="https://pkg.go.dev/github.com/anthropics/anthropic-sdk-go/v2">anthropic</a>.<a href="https://pkg.go.dev/github.com/anthropics/anthropic-sdk-go/v2#BetaIPAllowlistVersionMismatchErrorDetails">BetaIPAllowlistVersionMismatchErrorDetails</a>
- <a href="https://pkg.go.dev/github.com/anthropics/anthropic-sdk-go/v2">anthropic</a>.<a href="https://pkg.go.dev/github.com/anthropics/anthropic-sdk-go/v2#BetaIPAllowlistWouldLockOutErrorDetails">BetaIPAllowlistWouldLockOutErrorDetails</a>

Methods:

- <code title="get /v1/organizations/ip_allowlist">client.Beta.Organization.IPAllowlist.<a href="https://pkg.go.dev/github.com/anthropics/anthropic-sdk-go/v2#BetaOrganizationIPAllowlistService.Get">Get</a>(ctx <a href="https://pkg.go.dev/context">context</a>.<a href="https://pkg.go.dev/context#Context">Context</a>, query <a href="https://pkg.go.dev/github.com/anthropics/anthropic-sdk-go/v2">anthropic</a>.<a href="https://pkg.go.dev/github.com/anthropics/anthropic-sdk-go/v2#BetaOrganizationIPAllowlistGetParams">BetaOrganizationIPAllowlistGetParams</a>) (\*<a href="https://pkg.go.dev/github.com/anthropics/anthropic-sdk-go/v2">anthropic</a>.<a href="https://pkg.go.dev/github.com/anthropics/anthropic-sdk-go/v2#BetaIPAllowlist">BetaIPAllowlist</a>, <a href="https://pkg.go.dev/builtin#error">error</a>)</code>
- <code title="post /v1/organizations/ip_allowlist">client.Beta.Organization.IPAllowlist.<a href="https://pkg.go.dev/github.com/anthropics/anthropic-sdk-go/v2#BetaOrganizationIPAllowlistService.Update">Update</a>(ctx <a href="https://pkg.go.dev/context">context</a>.<a href="https://pkg.go.dev/context#Context">Context</a>, params <a href="https://pkg.go.dev/github.com/anthropics/anthropic-sdk-go/v2">anthropic</a>.<a href="https://pkg.go.dev/github.com/anthropics/anthropic-sdk-go/v2#BetaOrganizationIPAllowlistUpdateParams">BetaOrganizationIPAllowlistUpdateParams</a>) (\*<a href="https://pkg.go.dev/github.com/anthropics/anthropic-sdk-go/v2">anthropic</a>.<a href="https://pkg.go.dev/github.com/anthropics/anthropic-sdk-go/v2#BetaIPAllowlist">BetaIPAllowlist</a>, <a href="https://pkg.go.dev/builtin#error">error</a>)</code>

### Analytics

Params Types:

- <a href="https://pkg.go.dev/github.com/anthropics/anthropic-sdk-go/v2">anthropic</a>.<a href="https://pkg.go.dev/github.com/anthropics/anthropic-sdk-go/v2#BetaAnalyticsActorType">BetaAnalyticsActorType</a>
- <a href="https://pkg.go.dev/github.com/anthropics/anthropic-sdk-go/v2">anthropic</a>.<a href="https://pkg.go.dev/github.com/anthropics/anthropic-sdk-go/v2#BetaAnalyticsArtifactGroupBy">BetaAnalyticsArtifactGroupBy</a>
- <a href="https://pkg.go.dev/github.com/anthropics/anthropic-sdk-go/v2">anthropic</a>.<a href="https://pkg.go.dev/github.com/anthropics/anthropic-sdk-go/v2#BetaAnalyticsClaudeTagCategory">BetaAnalyticsClaudeTagCategory</a>
- <a href="https://pkg.go.dev/github.com/anthropics/anthropic-sdk-go/v2">anthropic</a>.<a href="https://pkg.go.dev/github.com/anthropics/anthropic-sdk-go/v2#BetaAnalyticsConnectorGroupBy">BetaAnalyticsConnectorGroupBy</a>
- <a href="https://pkg.go.dev/github.com/anthropics/anthropic-sdk-go/v2">anthropic</a>.<a href="https://pkg.go.dev/github.com/anthropics/anthropic-sdk-go/v2#BetaAnalyticsContextWindow">BetaAnalyticsContextWindow</a>
- <a href="https://pkg.go.dev/github.com/anthropics/anthropic-sdk-go/v2">anthropic</a>.<a href="https://pkg.go.dev/github.com/anthropics/anthropic-sdk-go/v2#BetaAnalyticsInferenceGeoFilter">BetaAnalyticsInferenceGeoFilter</a>
- <a href="https://pkg.go.dev/github.com/anthropics/anthropic-sdk-go/v2">anthropic</a>.<a href="https://pkg.go.dev/github.com/anthropics/anthropic-sdk-go/v2#BetaAnalyticsOrder">BetaAnalyticsOrder</a>
- <a href="https://pkg.go.dev/github.com/anthropics/anthropic-sdk-go/v2">anthropic</a>.<a href="https://pkg.go.dev/github.com/anthropics/anthropic-sdk-go/v2#BetaAnalyticsPluginGroupBy">BetaAnalyticsPluginGroupBy</a>
- <a href="https://pkg.go.dev/github.com/anthropics/anthropic-sdk-go/v2">anthropic</a>.<a href="https://pkg.go.dev/github.com/anthropics/anthropic-sdk-go/v2#BetaAnalyticsProductFilter">BetaAnalyticsProductFilter</a>
- <a href="https://pkg.go.dev/github.com/anthropics/anthropic-sdk-go/v2">anthropic</a>.<a href="https://pkg.go.dev/github.com/anthropics/anthropic-sdk-go/v2#BetaAnalyticsProjectGroupBy">BetaAnalyticsProjectGroupBy</a>
- <a href="https://pkg.go.dev/github.com/anthropics/anthropic-sdk-go/v2">anthropic</a>.<a href="https://pkg.go.dev/github.com/anthropics/anthropic-sdk-go/v2#BetaAnalyticsServiceTier">BetaAnalyticsServiceTier</a>
- <a href="https://pkg.go.dev/github.com/anthropics/anthropic-sdk-go/v2">anthropic</a>.<a href="https://pkg.go.dev/github.com/anthropics/anthropic-sdk-go/v2#BetaAnalyticsSessionProjectGroupBy">BetaAnalyticsSessionProjectGroupBy</a>
- <a href="https://pkg.go.dev/github.com/anthropics/anthropic-sdk-go/v2">anthropic</a>.<a href="https://pkg.go.dev/github.com/anthropics/anthropic-sdk-go/v2#BetaAnalyticsSkillGroupBy">BetaAnalyticsSkillGroupBy</a>
- <a href="https://pkg.go.dev/github.com/anthropics/anthropic-sdk-go/v2">anthropic</a>.<a href="https://pkg.go.dev/github.com/anthropics/anthropic-sdk-go/v2#BetaAnalyticsSpeed">BetaAnalyticsSpeed</a>
- <a href="https://pkg.go.dev/github.com/anthropics/anthropic-sdk-go/v2">anthropic</a>.<a href="https://pkg.go.dev/github.com/anthropics/anthropic-sdk-go/v2#BetaAnalyticsTimeBucketWidth">BetaAnalyticsTimeBucketWidth</a>
- <a href="https://pkg.go.dev/github.com/anthropics/anthropic-sdk-go/v2">anthropic</a>.<a href="https://pkg.go.dev/github.com/anthropics/anthropic-sdk-go/v2#BetaAnalyticsUsageCostProductFilter">BetaAnalyticsUsageCostProductFilter</a>
- <a href="https://pkg.go.dev/github.com/anthropics/anthropic-sdk-go/v2">anthropic</a>.<a href="https://pkg.go.dev/github.com/anthropics/anthropic-sdk-go/v2#BetaAnalyticsUsageCostSortOrder">BetaAnalyticsUsageCostSortOrder</a>
- <a href="https://pkg.go.dev/github.com/anthropics/anthropic-sdk-go/v2">anthropic</a>.<a href="https://pkg.go.dev/github.com/anthropics/anthropic-sdk-go/v2#BetaAnalyticsUserGroupBy">BetaAnalyticsUserGroupBy</a>

Response Types:

- <a href="https://pkg.go.dev/github.com/anthropics/anthropic-sdk-go/v2">anthropic</a>.<a href="https://pkg.go.dev/github.com/anthropics/anthropic-sdk-go/v2#BetaAnalyticsActorUnion">BetaAnalyticsActorUnion</a>
- <a href="https://pkg.go.dev/github.com/anthropics/anthropic-sdk-go/v2">anthropic</a>.<a href="https://pkg.go.dev/github.com/anthropics/anthropic-sdk-go/v2#BetaAnalyticsActorType">BetaAnalyticsActorType</a>
- <a href="https://pkg.go.dev/github.com/anthropics/anthropic-sdk-go/v2">anthropic</a>.<a href="https://pkg.go.dev/github.com/anthropics/anthropic-sdk-go/v2#BetaAnalyticsAPIActor">BetaAnalyticsAPIActor</a>
- <a href="https://pkg.go.dev/github.com/anthropics/anthropic-sdk-go/v2">anthropic</a>.<a href="https://pkg.go.dev/github.com/anthropics/anthropic-sdk-go/v2#BetaAnalyticsArtifactActivity">BetaAnalyticsArtifactActivity</a>
- <a href="https://pkg.go.dev/github.com/anthropics/anthropic-sdk-go/v2">anthropic</a>.<a href="https://pkg.go.dev/github.com/anthropics/anthropic-sdk-go/v2#BetaAnalyticsChatCoworkUnifiedChatMetrics">BetaAnalyticsChatCoworkUnifiedChatMetrics</a>
- <a href="https://pkg.go.dev/github.com/anthropics/anthropic-sdk-go/v2">anthropic</a>.<a href="https://pkg.go.dev/github.com/anthropics/anthropic-sdk-go/v2#BetaAnalyticsChatCoworkUnifiedMetrics">BetaAnalyticsChatCoworkUnifiedMetrics</a>
- <a href="https://pkg.go.dev/github.com/anthropics/anthropic-sdk-go/v2">anthropic</a>.<a href="https://pkg.go.dev/github.com/anthropics/anthropic-sdk-go/v2#BetaAnalyticsChatCoworkUnifiedSessionsMetrics">BetaAnalyticsChatCoworkUnifiedSessionsMetrics</a>
- <a href="https://pkg.go.dev/github.com/anthropics/anthropic-sdk-go/v2">anthropic</a>.<a href="https://pkg.go.dev/github.com/anthropics/anthropic-sdk-go/v2#BetaAnalyticsChatMetrics">BetaAnalyticsChatMetrics</a>
- <a href="https://pkg.go.dev/github.com/anthropics/anthropic-sdk-go/v2">anthropic</a>.<a href="https://pkg.go.dev/github.com/anthropics/anthropic-sdk-go/v2#BetaAnalyticsClaudeCodeMetrics">BetaAnalyticsClaudeCodeMetrics</a>
- <a href="https://pkg.go.dev/github.com/anthropics/anthropic-sdk-go/v2">anthropic</a>.<a href="https://pkg.go.dev/github.com/anthropics/anthropic-sdk-go/v2#BetaAnalyticsClaudeTagCategory">BetaAnalyticsClaudeTagCategory</a>
- <a href="https://pkg.go.dev/github.com/anthropics/anthropic-sdk-go/v2">anthropic</a>.<a href="https://pkg.go.dev/github.com/anthropics/anthropic-sdk-go/v2#BetaAnalyticsClaudeTagMetrics">BetaAnalyticsClaudeTagMetrics</a>
- <a href="https://pkg.go.dev/github.com/anthropics/anthropic-sdk-go/v2">anthropic</a>.<a href="https://pkg.go.dev/github.com/anthropics/anthropic-sdk-go/v2#BetaAnalyticsConnectorActivity">BetaAnalyticsConnectorActivity</a>
- <a href="https://pkg.go.dev/github.com/anthropics/anthropic-sdk-go/v2">anthropic</a>.<a href="https://pkg.go.dev/github.com/anthropics/anthropic-sdk-go/v2#BetaAnalyticsConnectorChatCoworkUnifiedChatMetrics">BetaAnalyticsConnectorChatCoworkUnifiedChatMetrics</a>
- <a href="https://pkg.go.dev/github.com/anthropics/anthropic-sdk-go/v2">anthropic</a>.<a href="https://pkg.go.dev/github.com/anthropics/anthropic-sdk-go/v2#BetaAnalyticsConnectorChatCoworkUnifiedMetrics">BetaAnalyticsConnectorChatCoworkUnifiedMetrics</a>
- <a href="https://pkg.go.dev/github.com/anthropics/anthropic-sdk-go/v2">anthropic</a>.<a href="https://pkg.go.dev/github.com/anthropics/anthropic-sdk-go/v2#BetaAnalyticsConnectorChatCoworkUnifiedSessionsMetrics">BetaAnalyticsConnectorChatCoworkUnifiedSessionsMetrics</a>
- <a href="https://pkg.go.dev/github.com/anthropics/anthropic-sdk-go/v2">anthropic</a>.<a href="https://pkg.go.dev/github.com/anthropics/anthropic-sdk-go/v2#BetaAnalyticsConnectorChatMetrics">BetaAnalyticsConnectorChatMetrics</a>
- <a href="https://pkg.go.dev/github.com/anthropics/anthropic-sdk-go/v2">anthropic</a>.<a href="https://pkg.go.dev/github.com/anthropics/anthropic-sdk-go/v2#BetaAnalyticsConnectorClaudeCodeMetrics">BetaAnalyticsConnectorClaudeCodeMetrics</a>
- <a href="https://pkg.go.dev/github.com/anthropics/anthropic-sdk-go/v2">anthropic</a>.<a href="https://pkg.go.dev/github.com/anthropics/anthropic-sdk-go/v2#BetaAnalyticsConnectorCoworkMetrics">BetaAnalyticsConnectorCoworkMetrics</a>
- <a href="https://pkg.go.dev/github.com/anthropics/anthropic-sdk-go/v2">anthropic</a>.<a href="https://pkg.go.dev/github.com/anthropics/anthropic-sdk-go/v2#BetaAnalyticsConnectorOfficeMetrics">BetaAnalyticsConnectorOfficeMetrics</a>
- <a href="https://pkg.go.dev/github.com/anthropics/anthropic-sdk-go/v2">anthropic</a>.<a href="https://pkg.go.dev/github.com/anthropics/anthropic-sdk-go/v2#BetaAnalyticsConnectorOfficeProductMetrics">BetaAnalyticsConnectorOfficeProductMetrics</a>
- <a href="https://pkg.go.dev/github.com/anthropics/anthropic-sdk-go/v2">anthropic</a>.<a href="https://pkg.go.dev/github.com/anthropics/anthropic-sdk-go/v2#BetaAnalyticsContextWindow">BetaAnalyticsContextWindow</a>
- <a href="https://pkg.go.dev/github.com/anthropics/anthropic-sdk-go/v2">anthropic</a>.<a href="https://pkg.go.dev/github.com/anthropics/anthropic-sdk-go/v2#BetaAnalyticsCoreCodeMetrics">BetaAnalyticsCoreCodeMetrics</a>
- <a href="https://pkg.go.dev/github.com/anthropics/anthropic-sdk-go/v2">anthropic</a>.<a href="https://pkg.go.dev/github.com/anthropics/anthropic-sdk-go/v2#BetaAnalyticsCostBucketedResult">BetaAnalyticsCostBucketedResult</a>
- <a href="https://pkg.go.dev/github.com/anthropics/anthropic-sdk-go/v2">anthropic</a>.<a href="https://pkg.go.dev/github.com/anthropics/anthropic-sdk-go/v2#BetaAnalyticsCostReportTimeBucket">BetaAnalyticsCostReportTimeBucket</a>
- <a href="https://pkg.go.dev/github.com/anthropics/anthropic-sdk-go/v2">anthropic</a>.<a href="https://pkg.go.dev/github.com/anthropics/anthropic-sdk-go/v2#BetaAnalyticsCostType">BetaAnalyticsCostType</a>
- <a href="https://pkg.go.dev/github.com/anthropics/anthropic-sdk-go/v2">anthropic</a>.<a href="https://pkg.go.dev/github.com/anthropics/anthropic-sdk-go/v2#BetaAnalyticsCostUsersItem">BetaAnalyticsCostUsersItem</a>
- <a href="https://pkg.go.dev/github.com/anthropics/anthropic-sdk-go/v2">anthropic</a>.<a href="https://pkg.go.dev/github.com/anthropics/anthropic-sdk-go/v2#BetaAnalyticsCoworkMetrics">BetaAnalyticsCoworkMetrics</a>
- <a href="https://pkg.go.dev/github.com/anthropics/anthropic-sdk-go/v2">anthropic</a>.<a href="https://pkg.go.dev/github.com/anthropics/anthropic-sdk-go/v2#BetaAnalyticsDesignMetrics">BetaAnalyticsDesignMetrics</a>
- <a href="https://pkg.go.dev/github.com/anthropics/anthropic-sdk-go/v2">anthropic</a>.<a href="https://pkg.go.dev/github.com/anthropics/anthropic-sdk-go/v2#BetaAnalyticsFederatedActor">BetaAnalyticsFederatedActor</a>
- <a href="https://pkg.go.dev/github.com/anthropics/anthropic-sdk-go/v2">anthropic</a>.<a href="https://pkg.go.dev/github.com/anthropics/anthropic-sdk-go/v2#BetaAnalyticsFederatedActorAWSProvider">BetaAnalyticsFederatedActorAWSProvider</a>
- <a href="https://pkg.go.dev/github.com/anthropics/anthropic-sdk-go/v2">anthropic</a>.<a href="https://pkg.go.dev/github.com/anthropics/anthropic-sdk-go/v2#BetaAnalyticsFederatedActorAzureProvider">BetaAnalyticsFederatedActorAzureProvider</a>
- <a href="https://pkg.go.dev/github.com/anthropics/anthropic-sdk-go/v2">anthropic</a>.<a href="https://pkg.go.dev/github.com/anthropics/anthropic-sdk-go/v2#BetaAnalyticsFederatedActorGCPProvider">BetaAnalyticsFederatedActorGCPProvider</a>
- <a href="https://pkg.go.dev/github.com/anthropics/anthropic-sdk-go/v2">anthropic</a>.<a href="https://pkg.go.dev/github.com/anthropics/anthropic-sdk-go/v2#BetaAnalyticsFederatedActorOIDCProvider">BetaAnalyticsFederatedActorOIDCProvider</a>
- <a href="https://pkg.go.dev/github.com/anthropics/anthropic-sdk-go/v2">anthropic</a>.<a href="https://pkg.go.dev/github.com/anthropics/anthropic-sdk-go/v2#BetaAnalyticsFederatedActorProviderUnion">BetaAnalyticsFederatedActorProviderUnion</a>
- <a href="https://pkg.go.dev/github.com/anthropics/anthropic-sdk-go/v2">anthropic</a>.<a href="https://pkg.go.dev/github.com/anthropics/anthropic-sdk-go/v2#BetaAnalyticsGroupedCostType">BetaAnalyticsGroupedCostType</a>
- <a href="https://pkg.go.dev/github.com/anthropics/anthropic-sdk-go/v2">anthropic</a>.<a href="https://pkg.go.dev/github.com/anthropics/anthropic-sdk-go/v2#BetaAnalyticsLinesOfCode">BetaAnalyticsLinesOfCode</a>
- <a href="https://pkg.go.dev/github.com/anthropics/anthropic-sdk-go/v2">anthropic</a>.<a href="https://pkg.go.dev/github.com/anthropics/anthropic-sdk-go/v2#BetaAnalyticsOfficeMetrics">BetaAnalyticsOfficeMetrics</a>
- <a href="https://pkg.go.dev/github.com/anthropics/anthropic-sdk-go/v2">anthropic</a>.<a href="https://pkg.go.dev/github.com/anthropics/anthropic-sdk-go/v2#BetaAnalyticsOfficeProductMetrics">BetaAnalyticsOfficeProductMetrics</a>
- <a href="https://pkg.go.dev/github.com/anthropics/anthropic-sdk-go/v2">anthropic</a>.<a href="https://pkg.go.dev/github.com/anthropics/anthropic-sdk-go/v2#BetaAnalyticsPluginActivity">BetaAnalyticsPluginActivity</a>
- <a href="https://pkg.go.dev/github.com/anthropics/anthropic-sdk-go/v2">anthropic</a>.<a href="https://pkg.go.dev/github.com/anthropics/anthropic-sdk-go/v2#BetaAnalyticsPluginChatCoworkUnifiedMetrics">BetaAnalyticsPluginChatCoworkUnifiedMetrics</a>
- <a href="https://pkg.go.dev/github.com/anthropics/anthropic-sdk-go/v2">anthropic</a>.<a href="https://pkg.go.dev/github.com/anthropics/anthropic-sdk-go/v2#BetaAnalyticsPluginClaudeCodeMetrics">BetaAnalyticsPluginClaudeCodeMetrics</a>
- <a href="https://pkg.go.dev/github.com/anthropics/anthropic-sdk-go/v2">anthropic</a>.<a href="https://pkg.go.dev/github.com/anthropics/anthropic-sdk-go/v2#BetaAnalyticsPluginCoworkMetrics">BetaAnalyticsPluginCoworkMetrics</a>
- <a href="https://pkg.go.dev/github.com/anthropics/anthropic-sdk-go/v2">anthropic</a>.<a href="https://pkg.go.dev/github.com/anthropics/anthropic-sdk-go/v2#BetaAnalyticsProjectActivity">BetaAnalyticsProjectActivity</a>
- <a href="https://pkg.go.dev/github.com/anthropics/anthropic-sdk-go/v2">anthropic</a>.<a href="https://pkg.go.dev/github.com/anthropics/anthropic-sdk-go/v2#BetaAnalyticsProjectCreatorActor">BetaAnalyticsProjectCreatorActor</a>
- <a href="https://pkg.go.dev/github.com/anthropics/anthropic-sdk-go/v2">anthropic</a>.<a href="https://pkg.go.dev/github.com/anthropics/anthropic-sdk-go/v2#BetaAnalyticsReportUserActor">BetaAnalyticsReportUserActor</a>
- <a href="https://pkg.go.dev/github.com/anthropics/anthropic-sdk-go/v2">anthropic</a>.<a href="https://pkg.go.dev/github.com/anthropics/anthropic-sdk-go/v2#BetaAnalyticsScienceMetrics">BetaAnalyticsScienceMetrics</a>
- <a href="https://pkg.go.dev/github.com/anthropics/anthropic-sdk-go/v2">anthropic</a>.<a href="https://pkg.go.dev/github.com/anthropics/anthropic-sdk-go/v2#BetaAnalyticsServerToolUse">BetaAnalyticsServerToolUse</a>
- <a href="https://pkg.go.dev/github.com/anthropics/anthropic-sdk-go/v2">anthropic</a>.<a href="https://pkg.go.dev/github.com/anthropics/anthropic-sdk-go/v2#BetaAnalyticsServiceAccountActor">BetaAnalyticsServiceAccountActor</a>
- <a href="https://pkg.go.dev/github.com/anthropics/anthropic-sdk-go/v2">anthropic</a>.<a href="https://pkg.go.dev/github.com/anthropics/anthropic-sdk-go/v2#BetaAnalyticsServiceTier">BetaAnalyticsServiceTier</a>
- <a href="https://pkg.go.dev/github.com/anthropics/anthropic-sdk-go/v2">anthropic</a>.<a href="https://pkg.go.dev/github.com/anthropics/anthropic-sdk-go/v2#BetaAnalyticsSessionProjectActivity">BetaAnalyticsSessionProjectActivity</a>
- <a href="https://pkg.go.dev/github.com/anthropics/anthropic-sdk-go/v2">anthropic</a>.<a href="https://pkg.go.dev/github.com/anthropics/anthropic-sdk-go/v2#BetaAnalyticsSessionProjectStatus">BetaAnalyticsSessionProjectStatus</a>
- <a href="https://pkg.go.dev/github.com/anthropics/anthropic-sdk-go/v2">anthropic</a>.<a href="https://pkg.go.dev/github.com/anthropics/anthropic-sdk-go/v2#BetaAnalyticsSingleDayActivitySummary">BetaAnalyticsSingleDayActivitySummary</a>
- <a href="https://pkg.go.dev/github.com/anthropics/anthropic-sdk-go/v2">anthropic</a>.<a href="https://pkg.go.dev/github.com/anthropics/anthropic-sdk-go/v2#BetaAnalyticsSkillActivity">BetaAnalyticsSkillActivity</a>
- <a href="https://pkg.go.dev/github.com/anthropics/anthropic-sdk-go/v2">anthropic</a>.<a href="https://pkg.go.dev/github.com/anthropics/anthropic-sdk-go/v2#BetaAnalyticsSkillChatCoworkUnifiedChatMetrics">BetaAnalyticsSkillChatCoworkUnifiedChatMetrics</a>
- <a href="https://pkg.go.dev/github.com/anthropics/anthropic-sdk-go/v2">anthropic</a>.<a href="https://pkg.go.dev/github.com/anthropics/anthropic-sdk-go/v2#BetaAnalyticsSkillChatCoworkUnifiedMetrics">BetaAnalyticsSkillChatCoworkUnifiedMetrics</a>
- <a href="https://pkg.go.dev/github.com/anthropics/anthropic-sdk-go/v2">anthropic</a>.<a href="https://pkg.go.dev/github.com/anthropics/anthropic-sdk-go/v2#BetaAnalyticsSkillChatCoworkUnifiedSessionsMetrics">BetaAnalyticsSkillChatCoworkUnifiedSessionsMetrics</a>
- <a href="https://pkg.go.dev/github.com/anthropics/anthropic-sdk-go/v2">anthropic</a>.<a href="https://pkg.go.dev/github.com/anthropics/anthropic-sdk-go/v2#BetaAnalyticsSkillChatMetrics">BetaAnalyticsSkillChatMetrics</a>
- <a href="https://pkg.go.dev/github.com/anthropics/anthropic-sdk-go/v2">anthropic</a>.<a href="https://pkg.go.dev/github.com/anthropics/anthropic-sdk-go/v2#BetaAnalyticsSkillClaudeCodeMetrics">BetaAnalyticsSkillClaudeCodeMetrics</a>
- <a href="https://pkg.go.dev/github.com/anthropics/anthropic-sdk-go/v2">anthropic</a>.<a href="https://pkg.go.dev/github.com/anthropics/anthropic-sdk-go/v2#BetaAnalyticsSkillCoworkMetrics">BetaAnalyticsSkillCoworkMetrics</a>
- <a href="https://pkg.go.dev/github.com/anthropics/anthropic-sdk-go/v2">anthropic</a>.<a href="https://pkg.go.dev/github.com/anthropics/anthropic-sdk-go/v2#BetaAnalyticsSkillOfficeMetrics">BetaAnalyticsSkillOfficeMetrics</a>
- <a href="https://pkg.go.dev/github.com/anthropics/anthropic-sdk-go/v2">anthropic</a>.<a href="https://pkg.go.dev/github.com/anthropics/anthropic-sdk-go/v2#BetaAnalyticsSkillOfficeProductMetrics">BetaAnalyticsSkillOfficeProductMetrics</a>
- <a href="https://pkg.go.dev/github.com/anthropics/anthropic-sdk-go/v2">anthropic</a>.<a href="https://pkg.go.dev/github.com/anthropics/anthropic-sdk-go/v2#BetaAnalyticsSpeed">BetaAnalyticsSpeed</a>
- <a href="https://pkg.go.dev/github.com/anthropics/anthropic-sdk-go/v2">anthropic</a>.<a href="https://pkg.go.dev/github.com/anthropics/anthropic-sdk-go/v2#BetaAnalyticsTokenType">BetaAnalyticsTokenType</a>
- <a href="https://pkg.go.dev/github.com/anthropics/anthropic-sdk-go/v2">anthropic</a>.<a href="https://pkg.go.dev/github.com/anthropics/anthropic-sdk-go/v2#BetaAnalyticsToolActionCounts">BetaAnalyticsToolActionCounts</a>
- <a href="https://pkg.go.dev/github.com/anthropics/anthropic-sdk-go/v2">anthropic</a>.<a href="https://pkg.go.dev/github.com/anthropics/anthropic-sdk-go/v2#BetaAnalyticsToolActions">BetaAnalyticsToolActions</a>
- <a href="https://pkg.go.dev/github.com/anthropics/anthropic-sdk-go/v2">anthropic</a>.<a href="https://pkg.go.dev/github.com/anthropics/anthropic-sdk-go/v2#BetaAnalyticsUsageBucketedResult">BetaAnalyticsUsageBucketedResult</a>
- <a href="https://pkg.go.dev/github.com/anthropics/anthropic-sdk-go/v2">anthropic</a>.<a href="https://pkg.go.dev/github.com/anthropics/anthropic-sdk-go/v2#BetaAnalyticsUsageCostInferenceGeo">BetaAnalyticsUsageCostInferenceGeo</a>
- <a href="https://pkg.go.dev/github.com/anthropics/anthropic-sdk-go/v2">anthropic</a>.<a href="https://pkg.go.dev/github.com/anthropics/anthropic-sdk-go/v2#BetaAnalyticsUsageReportTimeBucket">BetaAnalyticsUsageReportTimeBucket</a>
- <a href="https://pkg.go.dev/github.com/anthropics/anthropic-sdk-go/v2">anthropic</a>.<a href="https://pkg.go.dev/github.com/anthropics/anthropic-sdk-go/v2#BetaAnalyticsUsageUsersItem">BetaAnalyticsUsageUsersItem</a>
- <a href="https://pkg.go.dev/github.com/anthropics/anthropic-sdk-go/v2">anthropic</a>.<a href="https://pkg.go.dev/github.com/anthropics/anthropic-sdk-go/v2#BetaAnalyticsUser">BetaAnalyticsUser</a>
- <a href="https://pkg.go.dev/github.com/anthropics/anthropic-sdk-go/v2">anthropic</a>.<a href="https://pkg.go.dev/github.com/anthropics/anthropic-sdk-go/v2#BetaAnalyticsUserActivity">BetaAnalyticsUserActivity</a>
- <a href="https://pkg.go.dev/github.com/anthropics/anthropic-sdk-go/v2">anthropic</a>.<a href="https://pkg.go.dev/github.com/anthropics/anthropic-sdk-go/v2#BetaAnalyticsUserActor">BetaAnalyticsUserActor</a>

#### Summaries

Methods:

- <code title="get /v1/organizations/analytics/summaries">client.Beta.Organization.Analytics.Summaries.<a href="https://pkg.go.dev/github.com/anthropics/anthropic-sdk-go/v2#BetaOrganizationAnalyticsSummaryService.List">List</a>(ctx <a href="https://pkg.go.dev/context">context</a>.<a href="https://pkg.go.dev/context#Context">Context</a>, query <a href="https://pkg.go.dev/github.com/anthropics/anthropic-sdk-go/v2">anthropic</a>.<a href="https://pkg.go.dev/github.com/anthropics/anthropic-sdk-go/v2#BetaOrganizationAnalyticsSummaryListParams">BetaOrganizationAnalyticsSummaryListParams</a>) (\*<a href="https://pkg.go.dev/github.com/anthropics/anthropic-sdk-go/v2/packages/pagination">pagination</a>.<a href="https://pkg.go.dev/github.com/anthropics/anthropic-sdk-go/v2/packages/pagination#PageCursor">PageCursor</a>[<a href="https://pkg.go.dev/github.com/anthropics/anthropic-sdk-go/v2">anthropic</a>.<a href="https://pkg.go.dev/github.com/anthropics/anthropic-sdk-go/v2#BetaAnalyticsSingleDayActivitySummary">BetaAnalyticsSingleDayActivitySummary</a>], <a href="https://pkg.go.dev/builtin#error">error</a>)</code>

#### Users

Methods:

- <code title="get /v1/organizations/analytics/users">client.Beta.Organization.Analytics.Users.<a href="https://pkg.go.dev/github.com/anthropics/anthropic-sdk-go/v2#BetaOrganizationAnalyticsUserService.List">List</a>(ctx <a href="https://pkg.go.dev/context">context</a>.<a href="https://pkg.go.dev/context#Context">Context</a>, query <a href="https://pkg.go.dev/github.com/anthropics/anthropic-sdk-go/v2">anthropic</a>.<a href="https://pkg.go.dev/github.com/anthropics/anthropic-sdk-go/v2#BetaOrganizationAnalyticsUserListParams">BetaOrganizationAnalyticsUserListParams</a>) (\*<a href="https://pkg.go.dev/github.com/anthropics/anthropic-sdk-go/v2/packages/pagination">pagination</a>.<a href="https://pkg.go.dev/github.com/anthropics/anthropic-sdk-go/v2/packages/pagination#PageCursor">PageCursor</a>[<a href="https://pkg.go.dev/github.com/anthropics/anthropic-sdk-go/v2">anthropic</a>.<a href="https://pkg.go.dev/github.com/anthropics/anthropic-sdk-go/v2#BetaAnalyticsUserActivity">BetaAnalyticsUserActivity</a>], <a href="https://pkg.go.dev/builtin#error">error</a>)</code>

#### Apps

##### Chat

###### Projects

Methods:

- <code title="get /v1/organizations/analytics/apps/chat/projects">client.Beta.Organization.Analytics.Apps.Chat.Projects.<a href="https://pkg.go.dev/github.com/anthropics/anthropic-sdk-go/v2#BetaOrganizationAnalyticsAppChatProjectService.List">List</a>(ctx <a href="https://pkg.go.dev/context">context</a>.<a href="https://pkg.go.dev/context#Context">Context</a>, query <a href="https://pkg.go.dev/github.com/anthropics/anthropic-sdk-go/v2">anthropic</a>.<a href="https://pkg.go.dev/github.com/anthropics/anthropic-sdk-go/v2#BetaOrganizationAnalyticsAppChatProjectListParams">BetaOrganizationAnalyticsAppChatProjectListParams</a>) (\*<a href="https://pkg.go.dev/github.com/anthropics/anthropic-sdk-go/v2/packages/pagination">pagination</a>.<a href="https://pkg.go.dev/github.com/anthropics/anthropic-sdk-go/v2/packages/pagination#PageCursor">PageCursor</a>[<a href="https://pkg.go.dev/github.com/anthropics/anthropic-sdk-go/v2">anthropic</a>.<a href="https://pkg.go.dev/github.com/anthropics/anthropic-sdk-go/v2#BetaAnalyticsProjectActivity">BetaAnalyticsProjectActivity</a>], <a href="https://pkg.go.dev/builtin#error">error</a>)</code>

#### Projects

Methods:

- <code title="get /v1/organizations/analytics/projects">client.Beta.Organization.Analytics.Projects.<a href="https://pkg.go.dev/github.com/anthropics/anthropic-sdk-go/v2#BetaOrganizationAnalyticsProjectService.List">List</a>(ctx <a href="https://pkg.go.dev/context">context</a>.<a href="https://pkg.go.dev/context#Context">Context</a>, query <a href="https://pkg.go.dev/github.com/anthropics/anthropic-sdk-go/v2">anthropic</a>.<a href="https://pkg.go.dev/github.com/anthropics/anthropic-sdk-go/v2#BetaOrganizationAnalyticsProjectListParams">BetaOrganizationAnalyticsProjectListParams</a>) (\*<a href="https://pkg.go.dev/github.com/anthropics/anthropic-sdk-go/v2/packages/pagination">pagination</a>.<a href="https://pkg.go.dev/github.com/anthropics/anthropic-sdk-go/v2/packages/pagination#PageCursor">PageCursor</a>[<a href="https://pkg.go.dev/github.com/anthropics/anthropic-sdk-go/v2">anthropic</a>.<a href="https://pkg.go.dev/github.com/anthropics/anthropic-sdk-go/v2#BetaAnalyticsSessionProjectActivity">BetaAnalyticsSessionProjectActivity</a>], <a href="https://pkg.go.dev/builtin#error">error</a>)</code>

#### Connectors

Methods:

- <code title="get /v1/organizations/analytics/connectors">client.Beta.Organization.Analytics.Connectors.<a href="https://pkg.go.dev/github.com/anthropics/anthropic-sdk-go/v2#BetaOrganizationAnalyticsConnectorService.List">List</a>(ctx <a href="https://pkg.go.dev/context">context</a>.<a href="https://pkg.go.dev/context#Context">Context</a>, query <a href="https://pkg.go.dev/github.com/anthropics/anthropic-sdk-go/v2">anthropic</a>.<a href="https://pkg.go.dev/github.com/anthropics/anthropic-sdk-go/v2#BetaOrganizationAnalyticsConnectorListParams">BetaOrganizationAnalyticsConnectorListParams</a>) (\*<a href="https://pkg.go.dev/github.com/anthropics/anthropic-sdk-go/v2/packages/pagination">pagination</a>.<a href="https://pkg.go.dev/github.com/anthropics/anthropic-sdk-go/v2/packages/pagination#PageCursor">PageCursor</a>[<a href="https://pkg.go.dev/github.com/anthropics/anthropic-sdk-go/v2">anthropic</a>.<a href="https://pkg.go.dev/github.com/anthropics/anthropic-sdk-go/v2#BetaAnalyticsConnectorActivity">BetaAnalyticsConnectorActivity</a>], <a href="https://pkg.go.dev/builtin#error">error</a>)</code>

#### Plugins

Methods:

- <code title="get /v1/organizations/analytics/plugins">client.Beta.Organization.Analytics.Plugins.<a href="https://pkg.go.dev/github.com/anthropics/anthropic-sdk-go/v2#BetaOrganizationAnalyticsPluginService.List">List</a>(ctx <a href="https://pkg.go.dev/context">context</a>.<a href="https://pkg.go.dev/context#Context">Context</a>, query <a href="https://pkg.go.dev/github.com/anthropics/anthropic-sdk-go/v2">anthropic</a>.<a href="https://pkg.go.dev/github.com/anthropics/anthropic-sdk-go/v2#BetaOrganizationAnalyticsPluginListParams">BetaOrganizationAnalyticsPluginListParams</a>) (\*<a href="https://pkg.go.dev/github.com/anthropics/anthropic-sdk-go/v2/packages/pagination">pagination</a>.<a href="https://pkg.go.dev/github.com/anthropics/anthropic-sdk-go/v2/packages/pagination#PageCursor">PageCursor</a>[<a href="https://pkg.go.dev/github.com/anthropics/anthropic-sdk-go/v2">anthropic</a>.<a href="https://pkg.go.dev/github.com/anthropics/anthropic-sdk-go/v2#BetaAnalyticsPluginActivity">BetaAnalyticsPluginActivity</a>], <a href="https://pkg.go.dev/builtin#error">error</a>)</code>

#### Skills

Methods:

- <code title="get /v1/organizations/analytics/skills">client.Beta.Organization.Analytics.Skills.<a href="https://pkg.go.dev/github.com/anthropics/anthropic-sdk-go/v2#BetaOrganizationAnalyticsSkillService.List">List</a>(ctx <a href="https://pkg.go.dev/context">context</a>.<a href="https://pkg.go.dev/context#Context">Context</a>, query <a href="https://pkg.go.dev/github.com/anthropics/anthropic-sdk-go/v2">anthropic</a>.<a href="https://pkg.go.dev/github.com/anthropics/anthropic-sdk-go/v2#BetaOrganizationAnalyticsSkillListParams">BetaOrganizationAnalyticsSkillListParams</a>) (\*<a href="https://pkg.go.dev/github.com/anthropics/anthropic-sdk-go/v2/packages/pagination">pagination</a>.<a href="https://pkg.go.dev/github.com/anthropics/anthropic-sdk-go/v2/packages/pagination#PageCursor">PageCursor</a>[<a href="https://pkg.go.dev/github.com/anthropics/anthropic-sdk-go/v2">anthropic</a>.<a href="https://pkg.go.dev/github.com/anthropics/anthropic-sdk-go/v2#BetaAnalyticsSkillActivity">BetaAnalyticsSkillActivity</a>], <a href="https://pkg.go.dev/builtin#error">error</a>)</code>

#### Artifacts

Methods:

- <code title="get /v1/organizations/analytics/artifacts">client.Beta.Organization.Analytics.Artifacts.<a href="https://pkg.go.dev/github.com/anthropics/anthropic-sdk-go/v2#BetaOrganizationAnalyticsArtifactService.List">List</a>(ctx <a href="https://pkg.go.dev/context">context</a>.<a href="https://pkg.go.dev/context#Context">Context</a>, query <a href="https://pkg.go.dev/github.com/anthropics/anthropic-sdk-go/v2">anthropic</a>.<a href="https://pkg.go.dev/github.com/anthropics/anthropic-sdk-go/v2#BetaOrganizationAnalyticsArtifactListParams">BetaOrganizationAnalyticsArtifactListParams</a>) (\*<a href="https://pkg.go.dev/github.com/anthropics/anthropic-sdk-go/v2/packages/pagination">pagination</a>.<a href="https://pkg.go.dev/github.com/anthropics/anthropic-sdk-go/v2/packages/pagination#PageCursor">PageCursor</a>[<a href="https://pkg.go.dev/github.com/anthropics/anthropic-sdk-go/v2">anthropic</a>.<a href="https://pkg.go.dev/github.com/anthropics/anthropic-sdk-go/v2#BetaAnalyticsArtifactActivity">BetaAnalyticsArtifactActivity</a>], <a href="https://pkg.go.dev/builtin#error">error</a>)</code>

#### Usage

Params Types:

- <a href="https://pkg.go.dev/github.com/anthropics/anthropic-sdk-go/v2">anthropic</a>.<a href="https://pkg.go.dev/github.com/anthropics/anthropic-sdk-go/v2#BetaAnalyticsUsageGroupBy">BetaAnalyticsUsageGroupBy</a>
- <a href="https://pkg.go.dev/github.com/anthropics/anthropic-sdk-go/v2">anthropic</a>.<a href="https://pkg.go.dev/github.com/anthropics/anthropic-sdk-go/v2#BetaAnalyticsUsageOrderBy">BetaAnalyticsUsageOrderBy</a>

Response Types:

- <a href="https://pkg.go.dev/github.com/anthropics/anthropic-sdk-go/v2">anthropic</a>.<a href="https://pkg.go.dev/github.com/anthropics/anthropic-sdk-go/v2#BetaAnalyticsUsageGroup">BetaAnalyticsUsageGroup</a>
- <a href="https://pkg.go.dev/github.com/anthropics/anthropic-sdk-go/v2">anthropic</a>.<a href="https://pkg.go.dev/github.com/anthropics/anthropic-sdk-go/v2#BetaAnalyticsUsageItem">BetaAnalyticsUsageItem</a>
- <a href="https://pkg.go.dev/github.com/anthropics/anthropic-sdk-go/v2">anthropic</a>.<a href="https://pkg.go.dev/github.com/anthropics/anthropic-sdk-go/v2#BetaAnalyticsUsageMetrics">BetaAnalyticsUsageMetrics</a>

Methods:

- <code title="get /v1/organizations/analytics/usage">client.Beta.Organization.Analytics.Usage.<a href="https://pkg.go.dev/github.com/anthropics/anthropic-sdk-go/v2#BetaOrganizationAnalyticsUsageService.List">List</a>(ctx <a href="https://pkg.go.dev/context">context</a>.<a href="https://pkg.go.dev/context#Context">Context</a>, params <a href="https://pkg.go.dev/github.com/anthropics/anthropic-sdk-go/v2">anthropic</a>.<a href="https://pkg.go.dev/github.com/anthropics/anthropic-sdk-go/v2#BetaOrganizationAnalyticsUsageListParams">BetaOrganizationAnalyticsUsageListParams</a>) (\*<a href="https://pkg.go.dev/github.com/anthropics/anthropic-sdk-go/v2/packages/pagination">pagination</a>.<a href="https://pkg.go.dev/github.com/anthropics/anthropic-sdk-go/v2/packages/pagination#ReportPageCursor">ReportPageCursor</a>[<a href="https://pkg.go.dev/github.com/anthropics/anthropic-sdk-go/v2">anthropic</a>.<a href="https://pkg.go.dev/github.com/anthropics/anthropic-sdk-go/v2#BetaAnalyticsUsageItem">BetaAnalyticsUsageItem</a>], <a href="https://pkg.go.dev/builtin#error">error</a>)</code>

#### Cost

Params Types:

- <a href="https://pkg.go.dev/github.com/anthropics/anthropic-sdk-go/v2">anthropic</a>.<a href="https://pkg.go.dev/github.com/anthropics/anthropic-sdk-go/v2#BetaAnalyticsCostGroupBy">BetaAnalyticsCostGroupBy</a>
- <a href="https://pkg.go.dev/github.com/anthropics/anthropic-sdk-go/v2">anthropic</a>.<a href="https://pkg.go.dev/github.com/anthropics/anthropic-sdk-go/v2#BetaAnalyticsCostOrderBy">BetaAnalyticsCostOrderBy</a>

Response Types:

- <a href="https://pkg.go.dev/github.com/anthropics/anthropic-sdk-go/v2">anthropic</a>.<a href="https://pkg.go.dev/github.com/anthropics/anthropic-sdk-go/v2#BetaAnalyticsCostGroup">BetaAnalyticsCostGroup</a>
- <a href="https://pkg.go.dev/github.com/anthropics/anthropic-sdk-go/v2">anthropic</a>.<a href="https://pkg.go.dev/github.com/anthropics/anthropic-sdk-go/v2#BetaAnalyticsCostItem">BetaAnalyticsCostItem</a>
- <a href="https://pkg.go.dev/github.com/anthropics/anthropic-sdk-go/v2">anthropic</a>.<a href="https://pkg.go.dev/github.com/anthropics/anthropic-sdk-go/v2#BetaAnalyticsCostMetrics">BetaAnalyticsCostMetrics</a>

Methods:

- <code title="get /v1/organizations/analytics/cost">client.Beta.Organization.Analytics.Cost.<a href="https://pkg.go.dev/github.com/anthropics/anthropic-sdk-go/v2#BetaOrganizationAnalyticsCostService.List">List</a>(ctx <a href="https://pkg.go.dev/context">context</a>.<a href="https://pkg.go.dev/context#Context">Context</a>, params <a href="https://pkg.go.dev/github.com/anthropics/anthropic-sdk-go/v2">anthropic</a>.<a href="https://pkg.go.dev/github.com/anthropics/anthropic-sdk-go/v2#BetaOrganizationAnalyticsCostListParams">BetaOrganizationAnalyticsCostListParams</a>) (\*<a href="https://pkg.go.dev/github.com/anthropics/anthropic-sdk-go/v2/packages/pagination">pagination</a>.<a href="https://pkg.go.dev/github.com/anthropics/anthropic-sdk-go/v2/packages/pagination#ReportPageCursor">ReportPageCursor</a>[<a href="https://pkg.go.dev/github.com/anthropics/anthropic-sdk-go/v2">anthropic</a>.<a href="https://pkg.go.dev/github.com/anthropics/anthropic-sdk-go/v2#BetaAnalyticsCostItem">BetaAnalyticsCostItem</a>], <a href="https://pkg.go.dev/builtin#error">error</a>)</code>

#### UsageReport

Methods:

- <code title="get /v1/organizations/analytics/usage_report">client.Beta.Organization.Analytics.UsageReport.<a href="https://pkg.go.dev/github.com/anthropics/anthropic-sdk-go/v2#BetaOrganizationAnalyticsUsageReportService.List">List</a>(ctx <a href="https://pkg.go.dev/context">context</a>.<a href="https://pkg.go.dev/context#Context">Context</a>, query <a href="https://pkg.go.dev/github.com/anthropics/anthropic-sdk-go/v2">anthropic</a>.<a href="https://pkg.go.dev/github.com/anthropics/anthropic-sdk-go/v2#BetaOrganizationAnalyticsUsageReportListParams">BetaOrganizationAnalyticsUsageReportListParams</a>) (\*<a href="https://pkg.go.dev/github.com/anthropics/anthropic-sdk-go/v2/packages/pagination">pagination</a>.<a href="https://pkg.go.dev/github.com/anthropics/anthropic-sdk-go/v2/packages/pagination#ReportPageCursor">ReportPageCursor</a>[<a href="https://pkg.go.dev/github.com/anthropics/anthropic-sdk-go/v2">anthropic</a>.<a href="https://pkg.go.dev/github.com/anthropics/anthropic-sdk-go/v2#BetaAnalyticsUsageReportTimeBucket">BetaAnalyticsUsageReportTimeBucket</a>], <a href="https://pkg.go.dev/builtin#error">error</a>)</code>

#### UserUsageReport

Methods:

- <code title="get /v1/organizations/analytics/user_usage_report">client.Beta.Organization.Analytics.UserUsageReport.<a href="https://pkg.go.dev/github.com/anthropics/anthropic-sdk-go/v2#BetaOrganizationAnalyticsUserUsageReportService.List">List</a>(ctx <a href="https://pkg.go.dev/context">context</a>.<a href="https://pkg.go.dev/context#Context">Context</a>, query <a href="https://pkg.go.dev/github.com/anthropics/anthropic-sdk-go/v2">anthropic</a>.<a href="https://pkg.go.dev/github.com/anthropics/anthropic-sdk-go/v2#BetaOrganizationAnalyticsUserUsageReportListParams">BetaOrganizationAnalyticsUserUsageReportListParams</a>) (\*<a href="https://pkg.go.dev/github.com/anthropics/anthropic-sdk-go/v2/packages/pagination">pagination</a>.<a href="https://pkg.go.dev/github.com/anthropics/anthropic-sdk-go/v2/packages/pagination#ReportPageCursor">ReportPageCursor</a>[<a href="https://pkg.go.dev/github.com/anthropics/anthropic-sdk-go/v2">anthropic</a>.<a href="https://pkg.go.dev/github.com/anthropics/anthropic-sdk-go/v2#BetaAnalyticsUsageUsersItem">BetaAnalyticsUsageUsersItem</a>], <a href="https://pkg.go.dev/builtin#error">error</a>)</code>

#### CostReport

Methods:

- <code title="get /v1/organizations/analytics/cost_report">client.Beta.Organization.Analytics.CostReport.<a href="https://pkg.go.dev/github.com/anthropics/anthropic-sdk-go/v2#BetaOrganizationAnalyticsCostReportService.List">List</a>(ctx <a href="https://pkg.go.dev/context">context</a>.<a href="https://pkg.go.dev/context#Context">Context</a>, query <a href="https://pkg.go.dev/github.com/anthropics/anthropic-sdk-go/v2">anthropic</a>.<a href="https://pkg.go.dev/github.com/anthropics/anthropic-sdk-go/v2#BetaOrganizationAnalyticsCostReportListParams">BetaOrganizationAnalyticsCostReportListParams</a>) (\*<a href="https://pkg.go.dev/github.com/anthropics/anthropic-sdk-go/v2/packages/pagination">pagination</a>.<a href="https://pkg.go.dev/github.com/anthropics/anthropic-sdk-go/v2/packages/pagination#ReportPageCursor">ReportPageCursor</a>[<a href="https://pkg.go.dev/github.com/anthropics/anthropic-sdk-go/v2">anthropic</a>.<a href="https://pkg.go.dev/github.com/anthropics/anthropic-sdk-go/v2#BetaAnalyticsCostReportTimeBucket">BetaAnalyticsCostReportTimeBucket</a>], <a href="https://pkg.go.dev/builtin#error">error</a>)</code>

#### UserCostReport

Methods:

- <code title="get /v1/organizations/analytics/user_cost_report">client.Beta.Organization.Analytics.UserCostReport.<a href="https://pkg.go.dev/github.com/anthropics/anthropic-sdk-go/v2#BetaOrganizationAnalyticsUserCostReportService.List">List</a>(ctx <a href="https://pkg.go.dev/context">context</a>.<a href="https://pkg.go.dev/context#Context">Context</a>, query <a href="https://pkg.go.dev/github.com/anthropics/anthropic-sdk-go/v2">anthropic</a>.<a href="https://pkg.go.dev/github.com/anthropics/anthropic-sdk-go/v2#BetaOrganizationAnalyticsUserCostReportListParams">BetaOrganizationAnalyticsUserCostReportListParams</a>) (\*<a href="https://pkg.go.dev/github.com/anthropics/anthropic-sdk-go/v2/packages/pagination">pagination</a>.<a href="https://pkg.go.dev/github.com/anthropics/anthropic-sdk-go/v2/packages/pagination#ReportPageCursor">ReportPageCursor</a>[<a href="https://pkg.go.dev/github.com/anthropics/anthropic-sdk-go/v2">anthropic</a>.<a href="https://pkg.go.dev/github.com/anthropics/anthropic-sdk-go/v2#BetaAnalyticsCostUsersItem">BetaAnalyticsCostUsersItem</a>], <a href="https://pkg.go.dev/builtin#error">error</a>)</code>

### SpendLimits

Params Types:

- <a href="https://pkg.go.dev/github.com/anthropics/anthropic-sdk-go/v2">anthropic</a>.<a href="https://pkg.go.dev/github.com/anthropics/anthropic-sdk-go/v2#BetaSpendLimitOrganizationScopeParam">BetaSpendLimitOrganizationScopeParam</a>
- <a href="https://pkg.go.dev/github.com/anthropics/anthropic-sdk-go/v2">anthropic</a>.<a href="https://pkg.go.dev/github.com/anthropics/anthropic-sdk-go/v2#BetaSpendLimitPeriod">BetaSpendLimitPeriod</a>
- <a href="https://pkg.go.dev/github.com/anthropics/anthropic-sdk-go/v2">anthropic</a>.<a href="https://pkg.go.dev/github.com/anthropics/anthropic-sdk-go/v2#BetaSpendLimitUserScopeParam">BetaSpendLimitUserScopeParam</a>
- <a href="https://pkg.go.dev/github.com/anthropics/anthropic-sdk-go/v2">anthropic</a>.<a href="https://pkg.go.dev/github.com/anthropics/anthropic-sdk-go/v2#BetaSpendLimitWorkspaceScopeParam">BetaSpendLimitWorkspaceScopeParam</a>

Response Types:

- <a href="https://pkg.go.dev/github.com/anthropics/anthropic-sdk-go/v2">anthropic</a>.<a href="https://pkg.go.dev/github.com/anthropics/anthropic-sdk-go/v2#BetaSpendLimit">BetaSpendLimit</a>
- <a href="https://pkg.go.dev/github.com/anthropics/anthropic-sdk-go/v2">anthropic</a>.<a href="https://pkg.go.dev/github.com/anthropics/anthropic-sdk-go/v2#BetaSpendLimitAutoRaise">BetaSpendLimitAutoRaise</a>
- <a href="https://pkg.go.dev/github.com/anthropics/anthropic-sdk-go/v2">anthropic</a>.<a href="https://pkg.go.dev/github.com/anthropics/anthropic-sdk-go/v2#BetaSpendLimitAutoRaiseRevertsToUnion">BetaSpendLimitAutoRaiseRevertsToUnion</a>
- <a href="https://pkg.go.dev/github.com/anthropics/anthropic-sdk-go/v2">anthropic</a>.<a href="https://pkg.go.dev/github.com/anthropics/anthropic-sdk-go/v2#BetaSpendLimitAutoRaiseRevertsToAmount">BetaSpendLimitAutoRaiseRevertsToAmount</a>
- <a href="https://pkg.go.dev/github.com/anthropics/anthropic-sdk-go/v2">anthropic</a>.<a href="https://pkg.go.dev/github.com/anthropics/anthropic-sdk-go/v2#BetaSpendLimitAutoRaiseRevertsToInherited">BetaSpendLimitAutoRaiseRevertsToInherited</a>
- <a href="https://pkg.go.dev/github.com/anthropics/anthropic-sdk-go/v2">anthropic</a>.<a href="https://pkg.go.dev/github.com/anthropics/anthropic-sdk-go/v2#BetaSpendLimitOrganizationScope">BetaSpendLimitOrganizationScope</a>
- <a href="https://pkg.go.dev/github.com/anthropics/anthropic-sdk-go/v2">anthropic</a>.<a href="https://pkg.go.dev/github.com/anthropics/anthropic-sdk-go/v2#BetaSpendLimitOrganizationServiceScope">BetaSpendLimitOrganizationServiceScope</a>
- <a href="https://pkg.go.dev/github.com/anthropics/anthropic-sdk-go/v2">anthropic</a>.<a href="https://pkg.go.dev/github.com/anthropics/anthropic-sdk-go/v2#BetaSpendLimitPeriod">BetaSpendLimitPeriod</a>
- <a href="https://pkg.go.dev/github.com/anthropics/anthropic-sdk-go/v2">anthropic</a>.<a href="https://pkg.go.dev/github.com/anthropics/anthropic-sdk-go/v2#BetaSpendLimitRBACGroupScope">BetaSpendLimitRBACGroupScope</a>
- <a href="https://pkg.go.dev/github.com/anthropics/anthropic-sdk-go/v2">anthropic</a>.<a href="https://pkg.go.dev/github.com/anthropics/anthropic-sdk-go/v2#BetaSpendLimitScopedAPIKeyActor">BetaSpendLimitScopedAPIKeyActor</a>
- <a href="https://pkg.go.dev/github.com/anthropics/anthropic-sdk-go/v2">anthropic</a>.<a href="https://pkg.go.dev/github.com/anthropics/anthropic-sdk-go/v2#BetaSpendLimitSeatTierScope">BetaSpendLimitSeatTierScope</a>
- <a href="https://pkg.go.dev/github.com/anthropics/anthropic-sdk-go/v2">anthropic</a>.<a href="https://pkg.go.dev/github.com/anthropics/anthropic-sdk-go/v2#BetaSpendLimitUsageTierScope">BetaSpendLimitUsageTierScope</a>
- <a href="https://pkg.go.dev/github.com/anthropics/anthropic-sdk-go/v2">anthropic</a>.<a href="https://pkg.go.dev/github.com/anthropics/anthropic-sdk-go/v2#BetaSpendLimitUserActor">BetaSpendLimitUserActor</a>
- <a href="https://pkg.go.dev/github.com/anthropics/anthropic-sdk-go/v2">anthropic</a>.<a href="https://pkg.go.dev/github.com/anthropics/anthropic-sdk-go/v2#BetaSpendLimitUserScope">BetaSpendLimitUserScope</a>
- <a href="https://pkg.go.dev/github.com/anthropics/anthropic-sdk-go/v2">anthropic</a>.<a href="https://pkg.go.dev/github.com/anthropics/anthropic-sdk-go/v2#BetaSpendLimitWorkspaceScope">BetaSpendLimitWorkspaceScope</a>
- <a href="https://pkg.go.dev/github.com/anthropics/anthropic-sdk-go/v2">anthropic</a>.<a href="https://pkg.go.dev/github.com/anthropics/anthropic-sdk-go/v2#BetaSpendLimitsAdminAPIWritesNotEnabledErrorDetails">BetaSpendLimitsAdminAPIWritesNotEnabledErrorDetails</a>
- <a href="https://pkg.go.dev/github.com/anthropics/anthropic-sdk-go/v2">anthropic</a>.<a href="https://pkg.go.dev/github.com/anthropics/anthropic-sdk-go/v2#BetaSpendSummary">BetaSpendSummary</a>
- <a href="https://pkg.go.dev/github.com/anthropics/anthropic-sdk-go/v2">anthropic</a>.<a href="https://pkg.go.dev/github.com/anthropics/anthropic-sdk-go/v2#BetaOrganizationSpendLimitDeleteResponse">BetaOrganizationSpendLimitDeleteResponse</a>

Methods:

- <code title="get /v1/organizations/spend_limits/{spend_limit_id}">client.Beta.Organization.SpendLimits.<a href="https://pkg.go.dev/github.com/anthropics/anthropic-sdk-go/v2#BetaOrganizationSpendLimitService.Get">Get</a>(ctx <a href="https://pkg.go.dev/context">context</a>.<a href="https://pkg.go.dev/context#Context">Context</a>, spendLimitID <a href="https://pkg.go.dev/builtin#string">string</a>) (\*<a href="https://pkg.go.dev/github.com/anthropics/anthropic-sdk-go/v2">anthropic</a>.<a href="https://pkg.go.dev/github.com/anthropics/anthropic-sdk-go/v2#BetaSpendLimit">BetaSpendLimit</a>, <a href="https://pkg.go.dev/builtin#error">error</a>)</code>
- <code title="get /v1/organizations/spend_limits">client.Beta.Organization.SpendLimits.<a href="https://pkg.go.dev/github.com/anthropics/anthropic-sdk-go/v2#BetaOrganizationSpendLimitService.List">List</a>(ctx <a href="https://pkg.go.dev/context">context</a>.<a href="https://pkg.go.dev/context#Context">Context</a>, params <a href="https://pkg.go.dev/github.com/anthropics/anthropic-sdk-go/v2">anthropic</a>.<a href="https://pkg.go.dev/github.com/anthropics/anthropic-sdk-go/v2#BetaOrganizationSpendLimitListParams">BetaOrganizationSpendLimitListParams</a>) (\*<a href="https://pkg.go.dev/github.com/anthropics/anthropic-sdk-go/v2/packages/pagination">pagination</a>.<a href="https://pkg.go.dev/github.com/anthropics/anthropic-sdk-go/v2/packages/pagination#PageCursor">PageCursor</a>[<a href="https://pkg.go.dev/github.com/anthropics/anthropic-sdk-go/v2">anthropic</a>.<a href="https://pkg.go.dev/github.com/anthropics/anthropic-sdk-go/v2#BetaSpendLimit">BetaSpendLimit</a>], <a href="https://pkg.go.dev/builtin#error">error</a>)</code>
- <code title="delete /v1/organizations/spend_limits/{spend_limit_id}">client.Beta.Organization.SpendLimits.<a href="https://pkg.go.dev/github.com/anthropics/anthropic-sdk-go/v2#BetaOrganizationSpendLimitService.Delete">Delete</a>(ctx <a href="https://pkg.go.dev/context">context</a>.<a href="https://pkg.go.dev/context#Context">Context</a>, spendLimitID <a href="https://pkg.go.dev/builtin#string">string</a>) (\*<a href="https://pkg.go.dev/github.com/anthropics/anthropic-sdk-go/v2">anthropic</a>.<a href="https://pkg.go.dev/github.com/anthropics/anthropic-sdk-go/v2#BetaOrganizationSpendLimitDeleteResponse">BetaOrganizationSpendLimitDeleteResponse</a>, <a href="https://pkg.go.dev/builtin#error">error</a>)</code>
- <code title="post /v1/organizations/spend_limits">client.Beta.Organization.SpendLimits.<a href="https://pkg.go.dev/github.com/anthropics/anthropic-sdk-go/v2#BetaOrganizationSpendLimitService.Set">Set</a>(ctx <a href="https://pkg.go.dev/context">context</a>.<a href="https://pkg.go.dev/context#Context">Context</a>, params <a href="https://pkg.go.dev/github.com/anthropics/anthropic-sdk-go/v2">anthropic</a>.<a href="https://pkg.go.dev/github.com/anthropics/anthropic-sdk-go/v2#BetaOrganizationSpendLimitSetParams">BetaOrganizationSpendLimitSetParams</a>) (\*<a href="https://pkg.go.dev/github.com/anthropics/anthropic-sdk-go/v2">anthropic</a>.<a href="https://pkg.go.dev/github.com/anthropics/anthropic-sdk-go/v2#BetaSpendLimit">BetaSpendLimit</a>, <a href="https://pkg.go.dev/builtin#error">error</a>)</code>

#### Effective

Methods:

- <code title="get /v1/organizations/spend_limits/effective">client.Beta.Organization.SpendLimits.Effective.<a href="https://pkg.go.dev/github.com/anthropics/anthropic-sdk-go/v2#BetaOrganizationSpendLimitEffectiveService.List">List</a>(ctx <a href="https://pkg.go.dev/context">context</a>.<a href="https://pkg.go.dev/context#Context">Context</a>, query <a href="https://pkg.go.dev/github.com/anthropics/anthropic-sdk-go/v2">anthropic</a>.<a href="https://pkg.go.dev/github.com/anthropics/anthropic-sdk-go/v2#BetaOrganizationSpendLimitEffectiveListParams">BetaOrganizationSpendLimitEffectiveListParams</a>) (\*<a href="https://pkg.go.dev/github.com/anthropics/anthropic-sdk-go/v2/packages/pagination">pagination</a>.<a href="https://pkg.go.dev/github.com/anthropics/anthropic-sdk-go/v2/packages/pagination#PageCursor">PageCursor</a>[<a href="https://pkg.go.dev/github.com/anthropics/anthropic-sdk-go/v2">anthropic</a>.<a href="https://pkg.go.dev/github.com/anthropics/anthropic-sdk-go/v2#BetaSpendSummary">BetaSpendSummary</a>], <a href="https://pkg.go.dev/builtin#error">error</a>)</code>

#### IncreaseRequests

Params Types:

- <a href="https://pkg.go.dev/github.com/anthropics/anthropic-sdk-go/v2">anthropic</a>.<a href="https://pkg.go.dev/github.com/anthropics/anthropic-sdk-go/v2#BetaSpendLimitIncreaseRequestStatus">BetaSpendLimitIncreaseRequestStatus</a>

Response Types:

- <a href="https://pkg.go.dev/github.com/anthropics/anthropic-sdk-go/v2">anthropic</a>.<a href="https://pkg.go.dev/github.com/anthropics/anthropic-sdk-go/v2#BetaSpendLimitIncreaseRequest">BetaSpendLimitIncreaseRequest</a>
- <a href="https://pkg.go.dev/github.com/anthropics/anthropic-sdk-go/v2">anthropic</a>.<a href="https://pkg.go.dev/github.com/anthropics/anthropic-sdk-go/v2#BetaSpendLimitIncreaseRequestActorUnion">BetaSpendLimitIncreaseRequestActorUnion</a>
- <a href="https://pkg.go.dev/github.com/anthropics/anthropic-sdk-go/v2">anthropic</a>.<a href="https://pkg.go.dev/github.com/anthropics/anthropic-sdk-go/v2#BetaSpendLimitIncreaseRequestAutoApprovalResolution">BetaSpendLimitIncreaseRequestAutoApprovalResolution</a>
- <a href="https://pkg.go.dev/github.com/anthropics/anthropic-sdk-go/v2">anthropic</a>.<a href="https://pkg.go.dev/github.com/anthropics/anthropic-sdk-go/v2#BetaSpendLimitIncreaseRequestDecisionResolution">BetaSpendLimitIncreaseRequestDecisionResolution</a>
- <a href="https://pkg.go.dev/github.com/anthropics/anthropic-sdk-go/v2">anthropic</a>.<a href="https://pkg.go.dev/github.com/anthropics/anthropic-sdk-go/v2#BetaSpendLimitIncreaseRequestResolutionUnion">BetaSpendLimitIncreaseRequestResolutionUnion</a>
- <a href="https://pkg.go.dev/github.com/anthropics/anthropic-sdk-go/v2">anthropic</a>.<a href="https://pkg.go.dev/github.com/anthropics/anthropic-sdk-go/v2#BetaSpendLimitIncreaseRequestResolvedByUnion">BetaSpendLimitIncreaseRequestResolvedByUnion</a>
- <a href="https://pkg.go.dev/github.com/anthropics/anthropic-sdk-go/v2">anthropic</a>.<a href="https://pkg.go.dev/github.com/anthropics/anthropic-sdk-go/v2#BetaSpendLimitIncreaseRequestStatus">BetaSpendLimitIncreaseRequestStatus</a>
- <a href="https://pkg.go.dev/github.com/anthropics/anthropic-sdk-go/v2">anthropic</a>.<a href="https://pkg.go.dev/github.com/anthropics/anthropic-sdk-go/v2#BetaOrganizationSpendLimitIncreaseRequestApproveResponse">BetaOrganizationSpendLimitIncreaseRequestApproveResponse</a>

Methods:

- <code title="get /v1/organizations/spend_limit_increase_requests/{spend_limit_increase_request_id}">client.Beta.Organization.SpendLimits.IncreaseRequests.<a href="https://pkg.go.dev/github.com/anthropics/anthropic-sdk-go/v2#BetaOrganizationSpendLimitIncreaseRequestService.Get">Get</a>(ctx <a href="https://pkg.go.dev/context">context</a>.<a href="https://pkg.go.dev/context#Context">Context</a>, spendLimitIncreaseRequestID <a href="https://pkg.go.dev/builtin#string">string</a>) (\*<a href="https://pkg.go.dev/github.com/anthropics/anthropic-sdk-go/v2">anthropic</a>.<a href="https://pkg.go.dev/github.com/anthropics/anthropic-sdk-go/v2#BetaSpendLimitIncreaseRequest">BetaSpendLimitIncreaseRequest</a>, <a href="https://pkg.go.dev/builtin#error">error</a>)</code>
- <code title="get /v1/organizations/spend_limit_increase_requests">client.Beta.Organization.SpendLimits.IncreaseRequests.<a href="https://pkg.go.dev/github.com/anthropics/anthropic-sdk-go/v2#BetaOrganizationSpendLimitIncreaseRequestService.List">List</a>(ctx <a href="https://pkg.go.dev/context">context</a>.<a href="https://pkg.go.dev/context#Context">Context</a>, query <a href="https://pkg.go.dev/github.com/anthropics/anthropic-sdk-go/v2">anthropic</a>.<a href="https://pkg.go.dev/github.com/anthropics/anthropic-sdk-go/v2#BetaOrganizationSpendLimitIncreaseRequestListParams">BetaOrganizationSpendLimitIncreaseRequestListParams</a>) (\*<a href="https://pkg.go.dev/github.com/anthropics/anthropic-sdk-go/v2/packages/pagination">pagination</a>.<a href="https://pkg.go.dev/github.com/anthropics/anthropic-sdk-go/v2/packages/pagination#PageCursor">PageCursor</a>[<a href="https://pkg.go.dev/github.com/anthropics/anthropic-sdk-go/v2">anthropic</a>.<a href="https://pkg.go.dev/github.com/anthropics/anthropic-sdk-go/v2#BetaSpendLimitIncreaseRequest">BetaSpendLimitIncreaseRequest</a>], <a href="https://pkg.go.dev/builtin#error">error</a>)</code>
- <code title="post /v1/organizations/spend_limit_increase_requests/{spend_limit_increase_request_id}/approve">client.Beta.Organization.SpendLimits.IncreaseRequests.<a href="https://pkg.go.dev/github.com/anthropics/anthropic-sdk-go/v2#BetaOrganizationSpendLimitIncreaseRequestService.Approve">Approve</a>(ctx <a href="https://pkg.go.dev/context">context</a>.<a href="https://pkg.go.dev/context#Context">Context</a>, spendLimitIncreaseRequestID <a href="https://pkg.go.dev/builtin#string">string</a>, body <a href="https://pkg.go.dev/github.com/anthropics/anthropic-sdk-go/v2">anthropic</a>.<a href="https://pkg.go.dev/github.com/anthropics/anthropic-sdk-go/v2#BetaOrganizationSpendLimitIncreaseRequestApproveParams">BetaOrganizationSpendLimitIncreaseRequestApproveParams</a>) (\*<a href="https://pkg.go.dev/github.com/anthropics/anthropic-sdk-go/v2">anthropic</a>.<a href="https://pkg.go.dev/github.com/anthropics/anthropic-sdk-go/v2#BetaOrganizationSpendLimitIncreaseRequestApproveResponse">BetaOrganizationSpendLimitIncreaseRequestApproveResponse</a>, <a href="https://pkg.go.dev/builtin#error">error</a>)</code>
- <code title="post /v1/organizations/spend_limit_increase_requests/{spend_limit_increase_request_id}/deny">client.Beta.Organization.SpendLimits.IncreaseRequests.<a href="https://pkg.go.dev/github.com/anthropics/anthropic-sdk-go/v2#BetaOrganizationSpendLimitIncreaseRequestService.Deny">Deny</a>(ctx <a href="https://pkg.go.dev/context">context</a>.<a href="https://pkg.go.dev/context#Context">Context</a>, spendLimitIncreaseRequestID <a href="https://pkg.go.dev/builtin#string">string</a>, body <a href="https://pkg.go.dev/github.com/anthropics/anthropic-sdk-go/v2">anthropic</a>.<a href="https://pkg.go.dev/github.com/anthropics/anthropic-sdk-go/v2#BetaOrganizationSpendLimitIncreaseRequestDenyParams">BetaOrganizationSpendLimitIncreaseRequestDenyParams</a>) (\*<a href="https://pkg.go.dev/github.com/anthropics/anthropic-sdk-go/v2">anthropic</a>.<a href="https://pkg.go.dev/github.com/anthropics/anthropic-sdk-go/v2#BetaSpendLimitIncreaseRequest">BetaSpendLimitIncreaseRequest</a>, <a href="https://pkg.go.dev/builtin#error">error</a>)</code>

### RBACGroups

Response Types:

- <a href="https://pkg.go.dev/github.com/anthropics/anthropic-sdk-go/v2">anthropic</a>.<a href="https://pkg.go.dev/github.com/anthropics/anthropic-sdk-go/v2#BetaDeletedRBACGroup">BetaDeletedRBACGroup</a>
- <a href="https://pkg.go.dev/github.com/anthropics/anthropic-sdk-go/v2">anthropic</a>.<a href="https://pkg.go.dev/github.com/anthropics/anthropic-sdk-go/v2#BetaRBACGroup">BetaRBACGroup</a>
- <a href="https://pkg.go.dev/github.com/anthropics/anthropic-sdk-go/v2">anthropic</a>.<a href="https://pkg.go.dev/github.com/anthropics/anthropic-sdk-go/v2#BetaRBACGroupNotFoundErrorDetails">BetaRBACGroupNotFoundErrorDetails</a>

Methods:

- <code title="post /v1/organizations/rbac_groups">client.Beta.Organization.RBACGroups.<a href="https://pkg.go.dev/github.com/anthropics/anthropic-sdk-go/v2#BetaOrganizationRBACGroupService.New">New</a>(ctx <a href="https://pkg.go.dev/context">context</a>.<a href="https://pkg.go.dev/context#Context">Context</a>, body <a href="https://pkg.go.dev/github.com/anthropics/anthropic-sdk-go/v2">anthropic</a>.<a href="https://pkg.go.dev/github.com/anthropics/anthropic-sdk-go/v2#BetaOrganizationRBACGroupNewParams">BetaOrganizationRBACGroupNewParams</a>) (\*<a href="https://pkg.go.dev/github.com/anthropics/anthropic-sdk-go/v2">anthropic</a>.<a href="https://pkg.go.dev/github.com/anthropics/anthropic-sdk-go/v2#BetaRBACGroup">BetaRBACGroup</a>, <a href="https://pkg.go.dev/builtin#error">error</a>)</code>
- <code title="get /v1/organizations/rbac_groups/{rbac_group_id}">client.Beta.Organization.RBACGroups.<a href="https://pkg.go.dev/github.com/anthropics/anthropic-sdk-go/v2#BetaOrganizationRBACGroupService.Get">Get</a>(ctx <a href="https://pkg.go.dev/context">context</a>.<a href="https://pkg.go.dev/context#Context">Context</a>, rbacGroupID <a href="https://pkg.go.dev/builtin#string">string</a>) (\*<a href="https://pkg.go.dev/github.com/anthropics/anthropic-sdk-go/v2">anthropic</a>.<a href="https://pkg.go.dev/github.com/anthropics/anthropic-sdk-go/v2#BetaRBACGroup">BetaRBACGroup</a>, <a href="https://pkg.go.dev/builtin#error">error</a>)</code>
- <code title="post /v1/organizations/rbac_groups/{rbac_group_id}">client.Beta.Organization.RBACGroups.<a href="https://pkg.go.dev/github.com/anthropics/anthropic-sdk-go/v2#BetaOrganizationRBACGroupService.Update">Update</a>(ctx <a href="https://pkg.go.dev/context">context</a>.<a href="https://pkg.go.dev/context#Context">Context</a>, rbacGroupID <a href="https://pkg.go.dev/builtin#string">string</a>, body <a href="https://pkg.go.dev/github.com/anthropics/anthropic-sdk-go/v2">anthropic</a>.<a href="https://pkg.go.dev/github.com/anthropics/anthropic-sdk-go/v2#BetaOrganizationRBACGroupUpdateParams">BetaOrganizationRBACGroupUpdateParams</a>) (\*<a href="https://pkg.go.dev/github.com/anthropics/anthropic-sdk-go/v2">anthropic</a>.<a href="https://pkg.go.dev/github.com/anthropics/anthropic-sdk-go/v2#BetaRBACGroup">BetaRBACGroup</a>, <a href="https://pkg.go.dev/builtin#error">error</a>)</code>
- <code title="get /v1/organizations/rbac_groups">client.Beta.Organization.RBACGroups.<a href="https://pkg.go.dev/github.com/anthropics/anthropic-sdk-go/v2#BetaOrganizationRBACGroupService.List">List</a>(ctx <a href="https://pkg.go.dev/context">context</a>.<a href="https://pkg.go.dev/context#Context">Context</a>, query <a href="https://pkg.go.dev/github.com/anthropics/anthropic-sdk-go/v2">anthropic</a>.<a href="https://pkg.go.dev/github.com/anthropics/anthropic-sdk-go/v2#BetaOrganizationRBACGroupListParams">BetaOrganizationRBACGroupListParams</a>) (\*<a href="https://pkg.go.dev/github.com/anthropics/anthropic-sdk-go/v2/packages/pagination">pagination</a>.<a href="https://pkg.go.dev/github.com/anthropics/anthropic-sdk-go/v2/packages/pagination#PageCursor">PageCursor</a>[<a href="https://pkg.go.dev/github.com/anthropics/anthropic-sdk-go/v2">anthropic</a>.<a href="https://pkg.go.dev/github.com/anthropics/anthropic-sdk-go/v2#BetaRBACGroup">BetaRBACGroup</a>], <a href="https://pkg.go.dev/builtin#error">error</a>)</code>
- <code title="delete /v1/organizations/rbac_groups/{rbac_group_id}">client.Beta.Organization.RBACGroups.<a href="https://pkg.go.dev/github.com/anthropics/anthropic-sdk-go/v2#BetaOrganizationRBACGroupService.Delete">Delete</a>(ctx <a href="https://pkg.go.dev/context">context</a>.<a href="https://pkg.go.dev/context#Context">Context</a>, rbacGroupID <a href="https://pkg.go.dev/builtin#string">string</a>) (\*<a href="https://pkg.go.dev/github.com/anthropics/anthropic-sdk-go/v2">anthropic</a>.<a href="https://pkg.go.dev/github.com/anthropics/anthropic-sdk-go/v2#BetaDeletedRBACGroup">BetaDeletedRBACGroup</a>, <a href="https://pkg.go.dev/builtin#error">error</a>)</code>

#### Members

Response Types:

- <a href="https://pkg.go.dev/github.com/anthropics/anthropic-sdk-go/v2">anthropic</a>.<a href="https://pkg.go.dev/github.com/anthropics/anthropic-sdk-go/v2#BetaDeletedRBACGroupMember">BetaDeletedRBACGroupMember</a>
- <a href="https://pkg.go.dev/github.com/anthropics/anthropic-sdk-go/v2">anthropic</a>.<a href="https://pkg.go.dev/github.com/anthropics/anthropic-sdk-go/v2#BetaRBACGroupMember">BetaRBACGroupMember</a>

Methods:

- <code title="get /v1/organizations/rbac_groups/{rbac_group_id}/members">client.Beta.Organization.RBACGroups.Members.<a href="https://pkg.go.dev/github.com/anthropics/anthropic-sdk-go/v2#BetaOrganizationRBACGroupMemberService.List">List</a>(ctx <a href="https://pkg.go.dev/context">context</a>.<a href="https://pkg.go.dev/context#Context">Context</a>, rbacGroupID <a href="https://pkg.go.dev/builtin#string">string</a>, query <a href="https://pkg.go.dev/github.com/anthropics/anthropic-sdk-go/v2">anthropic</a>.<a href="https://pkg.go.dev/github.com/anthropics/anthropic-sdk-go/v2#BetaOrganizationRBACGroupMemberListParams">BetaOrganizationRBACGroupMemberListParams</a>) (\*<a href="https://pkg.go.dev/github.com/anthropics/anthropic-sdk-go/v2/packages/pagination">pagination</a>.<a href="https://pkg.go.dev/github.com/anthropics/anthropic-sdk-go/v2/packages/pagination#PageCursor">PageCursor</a>[<a href="https://pkg.go.dev/github.com/anthropics/anthropic-sdk-go/v2">anthropic</a>.<a href="https://pkg.go.dev/github.com/anthropics/anthropic-sdk-go/v2#BetaRBACGroupMember">BetaRBACGroupMember</a>], <a href="https://pkg.go.dev/builtin#error">error</a>)</code>
- <code title="post /v1/organizations/rbac_groups/{rbac_group_id}/members">client.Beta.Organization.RBACGroups.Members.<a href="https://pkg.go.dev/github.com/anthropics/anthropic-sdk-go/v2#BetaOrganizationRBACGroupMemberService.Add">Add</a>(ctx <a href="https://pkg.go.dev/context">context</a>.<a href="https://pkg.go.dev/context#Context">Context</a>, rbacGroupID <a href="https://pkg.go.dev/builtin#string">string</a>, body <a href="https://pkg.go.dev/github.com/anthropics/anthropic-sdk-go/v2">anthropic</a>.<a href="https://pkg.go.dev/github.com/anthropics/anthropic-sdk-go/v2#BetaOrganizationRBACGroupMemberAddParams">BetaOrganizationRBACGroupMemberAddParams</a>) (\*<a href="https://pkg.go.dev/github.com/anthropics/anthropic-sdk-go/v2">anthropic</a>.<a href="https://pkg.go.dev/github.com/anthropics/anthropic-sdk-go/v2#BetaRBACGroupMember">BetaRBACGroupMember</a>, <a href="https://pkg.go.dev/builtin#error">error</a>)</code>
- <code title="delete /v1/organizations/rbac_groups/{rbac_group_id}/members/{user_id}">client.Beta.Organization.RBACGroups.Members.<a href="https://pkg.go.dev/github.com/anthropics/anthropic-sdk-go/v2#BetaOrganizationRBACGroupMemberService.Remove">Remove</a>(ctx <a href="https://pkg.go.dev/context">context</a>.<a href="https://pkg.go.dev/context#Context">Context</a>, userID <a href="https://pkg.go.dev/builtin#string">string</a>, body <a href="https://pkg.go.dev/github.com/anthropics/anthropic-sdk-go/v2">anthropic</a>.<a href="https://pkg.go.dev/github.com/anthropics/anthropic-sdk-go/v2#BetaOrganizationRBACGroupMemberRemoveParams">BetaOrganizationRBACGroupMemberRemoveParams</a>) (\*<a href="https://pkg.go.dev/github.com/anthropics/anthropic-sdk-go/v2">anthropic</a>.<a href="https://pkg.go.dev/github.com/anthropics/anthropic-sdk-go/v2#BetaDeletedRBACGroupMember">BetaDeletedRBACGroupMember</a>, <a href="https://pkg.go.dev/builtin#error">error</a>)</code>

### RBACRoles

Response Types:

- <a href="https://pkg.go.dev/github.com/anthropics/anthropic-sdk-go/v2">anthropic</a>.<a href="https://pkg.go.dev/github.com/anthropics/anthropic-sdk-go/v2#BetaRBACRole">BetaRBACRole</a>
- <a href="https://pkg.go.dev/github.com/anthropics/anthropic-sdk-go/v2">anthropic</a>.<a href="https://pkg.go.dev/github.com/anthropics/anthropic-sdk-go/v2#BetaRBACRoleSourceUnion">BetaRBACRoleSourceUnion</a>
- <a href="https://pkg.go.dev/github.com/anthropics/anthropic-sdk-go/v2">anthropic</a>.<a href="https://pkg.go.dev/github.com/anthropics/anthropic-sdk-go/v2#BetaRBACRoleSourceBuiltIn">BetaRBACRoleSourceBuiltIn</a>
- <a href="https://pkg.go.dev/github.com/anthropics/anthropic-sdk-go/v2">anthropic</a>.<a href="https://pkg.go.dev/github.com/anthropics/anthropic-sdk-go/v2#BetaRBACRoleSourceCustom">BetaRBACRoleSourceCustom</a>

Methods:

- <code title="get /v1/organizations/rbac_roles/{rbac_role_id}">client.Beta.Organization.RBACRoles.<a href="https://pkg.go.dev/github.com/anthropics/anthropic-sdk-go/v2#BetaOrganizationRBACRoleService.Get">Get</a>(ctx <a href="https://pkg.go.dev/context">context</a>.<a href="https://pkg.go.dev/context#Context">Context</a>, rbacRoleID <a href="https://pkg.go.dev/builtin#string">string</a>) (\*<a href="https://pkg.go.dev/github.com/anthropics/anthropic-sdk-go/v2">anthropic</a>.<a href="https://pkg.go.dev/github.com/anthropics/anthropic-sdk-go/v2#BetaRBACRole">BetaRBACRole</a>, <a href="https://pkg.go.dev/builtin#error">error</a>)</code>
- <code title="get /v1/organizations/rbac_roles">client.Beta.Organization.RBACRoles.<a href="https://pkg.go.dev/github.com/anthropics/anthropic-sdk-go/v2#BetaOrganizationRBACRoleService.List">List</a>(ctx <a href="https://pkg.go.dev/context">context</a>.<a href="https://pkg.go.dev/context#Context">Context</a>, query <a href="https://pkg.go.dev/github.com/anthropics/anthropic-sdk-go/v2">anthropic</a>.<a href="https://pkg.go.dev/github.com/anthropics/anthropic-sdk-go/v2#BetaOrganizationRBACRoleListParams">BetaOrganizationRBACRoleListParams</a>) (\*<a href="https://pkg.go.dev/github.com/anthropics/anthropic-sdk-go/v2/packages/pagination">pagination</a>.<a href="https://pkg.go.dev/github.com/anthropics/anthropic-sdk-go/v2/packages/pagination#PageCursor">PageCursor</a>[<a href="https://pkg.go.dev/github.com/anthropics/anthropic-sdk-go/v2">anthropic</a>.<a href="https://pkg.go.dev/github.com/anthropics/anthropic-sdk-go/v2#BetaRBACRole">BetaRBACRole</a>], <a href="https://pkg.go.dev/builtin#error">error</a>)</code>

#### Permissions

Response Types:

- <a href="https://pkg.go.dev/github.com/anthropics/anthropic-sdk-go/v2">anthropic</a>.<a href="https://pkg.go.dev/github.com/anthropics/anthropic-sdk-go/v2#BetaRBACAllConnectorsPermissionResource">BetaRBACAllConnectorsPermissionResource</a>
- <a href="https://pkg.go.dev/github.com/anthropics/anthropic-sdk-go/v2">anthropic</a>.<a href="https://pkg.go.dev/github.com/anthropics/anthropic-sdk-go/v2#BetaRBACConnectorPermissionResource">BetaRBACConnectorPermissionResource</a>
- <a href="https://pkg.go.dev/github.com/anthropics/anthropic-sdk-go/v2">anthropic</a>.<a href="https://pkg.go.dev/github.com/anthropics/anthropic-sdk-go/v2#BetaRBACConnectorScopePermissionResource">BetaRBACConnectorScopePermissionResource</a>
- <a href="https://pkg.go.dev/github.com/anthropics/anthropic-sdk-go/v2">anthropic</a>.<a href="https://pkg.go.dev/github.com/anthropics/anthropic-sdk-go/v2#BetaRBACConnectorToolPermissionResource">BetaRBACConnectorToolPermissionResource</a>
- <a href="https://pkg.go.dev/github.com/anthropics/anthropic-sdk-go/v2">anthropic</a>.<a href="https://pkg.go.dev/github.com/anthropics/anthropic-sdk-go/v2#BetaRBACOrganizationPermissionResource">BetaRBACOrganizationPermissionResource</a>
- <a href="https://pkg.go.dev/github.com/anthropics/anthropic-sdk-go/v2">anthropic</a>.<a href="https://pkg.go.dev/github.com/anthropics/anthropic-sdk-go/v2#BetaRBACRolePermission">BetaRBACRolePermission</a>

Methods:

- <code title="get /v1/organizations/rbac_roles/{rbac_role_id}/permissions">client.Beta.Organization.RBACRoles.Permissions.<a href="https://pkg.go.dev/github.com/anthropics/anthropic-sdk-go/v2#BetaOrganizationRBACRolePermissionService.List">List</a>(ctx <a href="https://pkg.go.dev/context">context</a>.<a href="https://pkg.go.dev/context#Context">Context</a>, rbacRoleID <a href="https://pkg.go.dev/builtin#string">string</a>, query <a href="https://pkg.go.dev/github.com/anthropics/anthropic-sdk-go/v2">anthropic</a>.<a href="https://pkg.go.dev/github.com/anthropics/anthropic-sdk-go/v2#BetaOrganizationRBACRolePermissionListParams">BetaOrganizationRBACRolePermissionListParams</a>) (\*<a href="https://pkg.go.dev/github.com/anthropics/anthropic-sdk-go/v2/packages/pagination">pagination</a>.<a href="https://pkg.go.dev/github.com/anthropics/anthropic-sdk-go/v2/packages/pagination#PageCursor">PageCursor</a>[<a href="https://pkg.go.dev/github.com/anthropics/anthropic-sdk-go/v2">anthropic</a>.<a href="https://pkg.go.dev/github.com/anthropics/anthropic-sdk-go/v2#BetaRBACRolePermission">BetaRBACRolePermission</a>], <a href="https://pkg.go.dev/builtin#error">error</a>)</code>

### Plugins

Params Types:

- <a href="https://pkg.go.dev/github.com/anthropics/anthropic-sdk-go/v2">anthropic</a>.<a href="https://pkg.go.dev/github.com/anthropics/anthropic-sdk-go/v2#BetaPluginInstallationPreference">BetaPluginInstallationPreference</a>
- <a href="https://pkg.go.dev/github.com/anthropics/anthropic-sdk-go/v2">anthropic</a>.<a href="https://pkg.go.dev/github.com/anthropics/anthropic-sdk-go/v2#BetaPluginOwnerType">BetaPluginOwnerType</a>

Response Types:

- <a href="https://pkg.go.dev/github.com/anthropics/anthropic-sdk-go/v2">anthropic</a>.<a href="https://pkg.go.dev/github.com/anthropics/anthropic-sdk-go/v2#BetaDeletedPlugin">BetaDeletedPlugin</a>
- <a href="https://pkg.go.dev/github.com/anthropics/anthropic-sdk-go/v2">anthropic</a>.<a href="https://pkg.go.dev/github.com/anthropics/anthropic-sdk-go/v2#BetaPlugin">BetaPlugin</a>
- <a href="https://pkg.go.dev/github.com/anthropics/anthropic-sdk-go/v2">anthropic</a>.<a href="https://pkg.go.dev/github.com/anthropics/anthropic-sdk-go/v2#BetaPluginActorUnion">BetaPluginActorUnion</a>
- <a href="https://pkg.go.dev/github.com/anthropics/anthropic-sdk-go/v2">anthropic</a>.<a href="https://pkg.go.dev/github.com/anthropics/anthropic-sdk-go/v2#BetaPluginAPIActor">BetaPluginAPIActor</a>
- <a href="https://pkg.go.dev/github.com/anthropics/anthropic-sdk-go/v2">anthropic</a>.<a href="https://pkg.go.dev/github.com/anthropics/anthropic-sdk-go/v2#BetaPluginComponent">BetaPluginComponent</a>
- <a href="https://pkg.go.dev/github.com/anthropics/anthropic-sdk-go/v2">anthropic</a>.<a href="https://pkg.go.dev/github.com/anthropics/anthropic-sdk-go/v2#BetaPluginContentScan">BetaPluginContentScan</a>
- <a href="https://pkg.go.dev/github.com/anthropics/anthropic-sdk-go/v2">anthropic</a>.<a href="https://pkg.go.dev/github.com/anthropics/anthropic-sdk-go/v2#BetaPluginInstallationPreference">BetaPluginInstallationPreference</a>
- <a href="https://pkg.go.dev/github.com/anthropics/anthropic-sdk-go/v2">anthropic</a>.<a href="https://pkg.go.dev/github.com/anthropics/anthropic-sdk-go/v2#BetaPluginInstallationTargetUnion">BetaPluginInstallationTargetUnion</a>
- <a href="https://pkg.go.dev/github.com/anthropics/anthropic-sdk-go/v2">anthropic</a>.<a href="https://pkg.go.dev/github.com/anthropics/anthropic-sdk-go/v2#BetaPluginOwnerUnion">BetaPluginOwnerUnion</a>
- <a href="https://pkg.go.dev/github.com/anthropics/anthropic-sdk-go/v2">anthropic</a>.<a href="https://pkg.go.dev/github.com/anthropics/anthropic-sdk-go/v2#BetaPluginOwnerOrganization">BetaPluginOwnerOrganization</a>
- <a href="https://pkg.go.dev/github.com/anthropics/anthropic-sdk-go/v2">anthropic</a>.<a href="https://pkg.go.dev/github.com/anthropics/anthropic-sdk-go/v2#BetaPluginOwnerUser">BetaPluginOwnerUser</a>
- <a href="https://pkg.go.dev/github.com/anthropics/anthropic-sdk-go/v2">anthropic</a>.<a href="https://pkg.go.dev/github.com/anthropics/anthropic-sdk-go/v2#BetaPluginReach">BetaPluginReach</a>
- <a href="https://pkg.go.dev/github.com/anthropics/anthropic-sdk-go/v2">anthropic</a>.<a href="https://pkg.go.dev/github.com/anthropics/anthropic-sdk-go/v2#BetaPluginShareTargetUnion">BetaPluginShareTargetUnion</a>
- <a href="https://pkg.go.dev/github.com/anthropics/anthropic-sdk-go/v2">anthropic</a>.<a href="https://pkg.go.dev/github.com/anthropics/anthropic-sdk-go/v2#BetaPluginTargetOrganization">BetaPluginTargetOrganization</a>
- <a href="https://pkg.go.dev/github.com/anthropics/anthropic-sdk-go/v2">anthropic</a>.<a href="https://pkg.go.dev/github.com/anthropics/anthropic-sdk-go/v2#BetaPluginTargetOrganizationMember">BetaPluginTargetOrganizationMember</a>
- <a href="https://pkg.go.dev/github.com/anthropics/anthropic-sdk-go/v2">anthropic</a>.<a href="https://pkg.go.dev/github.com/anthropics/anthropic-sdk-go/v2#BetaPluginTargetRBACGroup">BetaPluginTargetRBACGroup</a>
- <a href="https://pkg.go.dev/github.com/anthropics/anthropic-sdk-go/v2">anthropic</a>.<a href="https://pkg.go.dev/github.com/anthropics/anthropic-sdk-go/v2#BetaPluginUserActor">BetaPluginUserActor</a>

Methods:

- <code title="post /v1/organizations/plugins">client.Beta.Organization.Plugins.<a href="https://pkg.go.dev/github.com/anthropics/anthropic-sdk-go/v2#BetaOrganizationPluginService.New">New</a>(ctx <a href="https://pkg.go.dev/context">context</a>.<a href="https://pkg.go.dev/context#Context">Context</a>, params <a href="https://pkg.go.dev/github.com/anthropics/anthropic-sdk-go/v2">anthropic</a>.<a href="https://pkg.go.dev/github.com/anthropics/anthropic-sdk-go/v2#BetaOrganizationPluginNewParams">BetaOrganizationPluginNewParams</a>) (\*<a href="https://pkg.go.dev/github.com/anthropics/anthropic-sdk-go/v2">anthropic</a>.<a href="https://pkg.go.dev/github.com/anthropics/anthropic-sdk-go/v2#BetaPlugin">BetaPlugin</a>, <a href="https://pkg.go.dev/builtin#error">error</a>)</code>
- <code title="get /v1/organizations/plugins/{plugin_id}">client.Beta.Organization.Plugins.<a href="https://pkg.go.dev/github.com/anthropics/anthropic-sdk-go/v2#BetaOrganizationPluginService.Get">Get</a>(ctx <a href="https://pkg.go.dev/context">context</a>.<a href="https://pkg.go.dev/context#Context">Context</a>, pluginID <a href="https://pkg.go.dev/builtin#string">string</a>, params <a href="https://pkg.go.dev/github.com/anthropics/anthropic-sdk-go/v2">anthropic</a>.<a href="https://pkg.go.dev/github.com/anthropics/anthropic-sdk-go/v2#BetaOrganizationPluginGetParams">BetaOrganizationPluginGetParams</a>) (\*<a href="https://pkg.go.dev/github.com/anthropics/anthropic-sdk-go/v2">anthropic</a>.<a href="https://pkg.go.dev/github.com/anthropics/anthropic-sdk-go/v2#BetaPlugin">BetaPlugin</a>, <a href="https://pkg.go.dev/builtin#error">error</a>)</code>
- <code title="post /v1/organizations/plugins/{plugin_id}">client.Beta.Organization.Plugins.<a href="https://pkg.go.dev/github.com/anthropics/anthropic-sdk-go/v2#BetaOrganizationPluginService.Update">Update</a>(ctx <a href="https://pkg.go.dev/context">context</a>.<a href="https://pkg.go.dev/context#Context">Context</a>, pluginID <a href="https://pkg.go.dev/builtin#string">string</a>, params <a href="https://pkg.go.dev/github.com/anthropics/anthropic-sdk-go/v2">anthropic</a>.<a href="https://pkg.go.dev/github.com/anthropics/anthropic-sdk-go/v2#BetaOrganizationPluginUpdateParams">BetaOrganizationPluginUpdateParams</a>) (\*<a href="https://pkg.go.dev/github.com/anthropics/anthropic-sdk-go/v2">anthropic</a>.<a href="https://pkg.go.dev/github.com/anthropics/anthropic-sdk-go/v2#BetaPlugin">BetaPlugin</a>, <a href="https://pkg.go.dev/builtin#error">error</a>)</code>
- <code title="get /v1/organizations/plugins">client.Beta.Organization.Plugins.<a href="https://pkg.go.dev/github.com/anthropics/anthropic-sdk-go/v2#BetaOrganizationPluginService.List">List</a>(ctx <a href="https://pkg.go.dev/context">context</a>.<a href="https://pkg.go.dev/context#Context">Context</a>, params <a href="https://pkg.go.dev/github.com/anthropics/anthropic-sdk-go/v2">anthropic</a>.<a href="https://pkg.go.dev/github.com/anthropics/anthropic-sdk-go/v2#BetaOrganizationPluginListParams">BetaOrganizationPluginListParams</a>) (\*<a href="https://pkg.go.dev/github.com/anthropics/anthropic-sdk-go/v2/packages/pagination">pagination</a>.<a href="https://pkg.go.dev/github.com/anthropics/anthropic-sdk-go/v2/packages/pagination#PageCursor">PageCursor</a>[<a href="https://pkg.go.dev/github.com/anthropics/anthropic-sdk-go/v2">anthropic</a>.<a href="https://pkg.go.dev/github.com/anthropics/anthropic-sdk-go/v2#BetaPlugin">BetaPlugin</a>], <a href="https://pkg.go.dev/builtin#error">error</a>)</code>
- <code title="delete /v1/organizations/plugins/{plugin_id}">client.Beta.Organization.Plugins.<a href="https://pkg.go.dev/github.com/anthropics/anthropic-sdk-go/v2#BetaOrganizationPluginService.Delete">Delete</a>(ctx <a href="https://pkg.go.dev/context">context</a>.<a href="https://pkg.go.dev/context#Context">Context</a>, pluginID <a href="https://pkg.go.dev/builtin#string">string</a>, body <a href="https://pkg.go.dev/github.com/anthropics/anthropic-sdk-go/v2">anthropic</a>.<a href="https://pkg.go.dev/github.com/anthropics/anthropic-sdk-go/v2#BetaOrganizationPluginDeleteParams">BetaOrganizationPluginDeleteParams</a>) (\*<a href="https://pkg.go.dev/github.com/anthropics/anthropic-sdk-go/v2">anthropic</a>.<a href="https://pkg.go.dev/github.com/anthropics/anthropic-sdk-go/v2#BetaDeletedPlugin">BetaDeletedPlugin</a>, <a href="https://pkg.go.dev/builtin#error">error</a>)</code>

#### Versions

Response Types:

- <a href="https://pkg.go.dev/github.com/anthropics/anthropic-sdk-go/v2">anthropic</a>.<a href="https://pkg.go.dev/github.com/anthropics/anthropic-sdk-go/v2#BetaPluginVersion">BetaPluginVersion</a>

Methods:

- <code title="post /v1/organizations/plugins/{plugin_id}/versions">client.Beta.Organization.Plugins.Versions.<a href="https://pkg.go.dev/github.com/anthropics/anthropic-sdk-go/v2#BetaOrganizationPluginVersionService.New">New</a>(ctx <a href="https://pkg.go.dev/context">context</a>.<a href="https://pkg.go.dev/context#Context">Context</a>, pluginID <a href="https://pkg.go.dev/builtin#string">string</a>, params <a href="https://pkg.go.dev/github.com/anthropics/anthropic-sdk-go/v2">anthropic</a>.<a href="https://pkg.go.dev/github.com/anthropics/anthropic-sdk-go/v2#BetaOrganizationPluginVersionNewParams">BetaOrganizationPluginVersionNewParams</a>) (\*<a href="https://pkg.go.dev/github.com/anthropics/anthropic-sdk-go/v2">anthropic</a>.<a href="https://pkg.go.dev/github.com/anthropics/anthropic-sdk-go/v2#BetaPluginVersion">BetaPluginVersion</a>, <a href="https://pkg.go.dev/builtin#error">error</a>)</code>
- <code title="get /v1/organizations/plugins/{plugin_id}/versions/{version}">client.Beta.Organization.Plugins.Versions.<a href="https://pkg.go.dev/github.com/anthropics/anthropic-sdk-go/v2#BetaOrganizationPluginVersionService.Get">Get</a>(ctx <a href="https://pkg.go.dev/context">context</a>.<a href="https://pkg.go.dev/context#Context">Context</a>, version <a href="https://pkg.go.dev/builtin#string">string</a>, params <a href="https://pkg.go.dev/github.com/anthropics/anthropic-sdk-go/v2">anthropic</a>.<a href="https://pkg.go.dev/github.com/anthropics/anthropic-sdk-go/v2#BetaOrganizationPluginVersionGetParams">BetaOrganizationPluginVersionGetParams</a>) (\*<a href="https://pkg.go.dev/github.com/anthropics/anthropic-sdk-go/v2">anthropic</a>.<a href="https://pkg.go.dev/github.com/anthropics/anthropic-sdk-go/v2#BetaPluginVersion">BetaPluginVersion</a>, <a href="https://pkg.go.dev/builtin#error">error</a>)</code>
- <code title="get /v1/organizations/plugins/{plugin_id}/versions">client.Beta.Organization.Plugins.Versions.<a href="https://pkg.go.dev/github.com/anthropics/anthropic-sdk-go/v2#BetaOrganizationPluginVersionService.List">List</a>(ctx <a href="https://pkg.go.dev/context">context</a>.<a href="https://pkg.go.dev/context#Context">Context</a>, pluginID <a href="https://pkg.go.dev/builtin#string">string</a>, params <a href="https://pkg.go.dev/github.com/anthropics/anthropic-sdk-go/v2">anthropic</a>.<a href="https://pkg.go.dev/github.com/anthropics/anthropic-sdk-go/v2#BetaOrganizationPluginVersionListParams">BetaOrganizationPluginVersionListParams</a>) (\*<a href="https://pkg.go.dev/github.com/anthropics/anthropic-sdk-go/v2/packages/pagination">pagination</a>.<a href="https://pkg.go.dev/github.com/anthropics/anthropic-sdk-go/v2/packages/pagination#PageCursor">PageCursor</a>[<a href="https://pkg.go.dev/github.com/anthropics/anthropic-sdk-go/v2">anthropic</a>.<a href="https://pkg.go.dev/github.com/anthropics/anthropic-sdk-go/v2#BetaPluginVersion">BetaPluginVersion</a>], <a href="https://pkg.go.dev/builtin#error">error</a>)</code>
- <code title="get /v1/organizations/plugins/{plugin_id}/versions/{version}/content">client.Beta.Organization.Plugins.Versions.<a href="https://pkg.go.dev/github.com/anthropics/anthropic-sdk-go/v2#BetaOrganizationPluginVersionService.Download">Download</a>(ctx <a href="https://pkg.go.dev/context">context</a>.<a href="https://pkg.go.dev/context#Context">Context</a>, version <a href="https://pkg.go.dev/builtin#string">string</a>, params <a href="https://pkg.go.dev/github.com/anthropics/anthropic-sdk-go/v2">anthropic</a>.<a href="https://pkg.go.dev/github.com/anthropics/anthropic-sdk-go/v2#BetaOrganizationPluginVersionDownloadParams">BetaOrganizationPluginVersionDownloadParams</a>) (\*http.Response, <a href="https://pkg.go.dev/builtin#error">error</a>)</code>

#### InstallationSettings

Response Types:

- <a href="https://pkg.go.dev/github.com/anthropics/anthropic-sdk-go/v2">anthropic</a>.<a href="https://pkg.go.dev/github.com/anthropics/anthropic-sdk-go/v2#BetaDeletedPluginInstallationSetting">BetaDeletedPluginInstallationSetting</a>
- <a href="https://pkg.go.dev/github.com/anthropics/anthropic-sdk-go/v2">anthropic</a>.<a href="https://pkg.go.dev/github.com/anthropics/anthropic-sdk-go/v2#BetaPluginInstallationSetting">BetaPluginInstallationSetting</a>

Methods:

- <code title="post /v1/organizations/plugins/{plugin_id}/installation_settings/{target}">client.Beta.Organization.Plugins.InstallationSettings.<a href="https://pkg.go.dev/github.com/anthropics/anthropic-sdk-go/v2#BetaOrganizationPluginInstallationSettingService.Update">Update</a>(ctx <a href="https://pkg.go.dev/context">context</a>.<a href="https://pkg.go.dev/context#Context">Context</a>, target <a href="https://pkg.go.dev/builtin#string">string</a>, params <a href="https://pkg.go.dev/github.com/anthropics/anthropic-sdk-go/v2">anthropic</a>.<a href="https://pkg.go.dev/github.com/anthropics/anthropic-sdk-go/v2#BetaOrganizationPluginInstallationSettingUpdateParams">BetaOrganizationPluginInstallationSettingUpdateParams</a>) (\*<a href="https://pkg.go.dev/github.com/anthropics/anthropic-sdk-go/v2">anthropic</a>.<a href="https://pkg.go.dev/github.com/anthropics/anthropic-sdk-go/v2#BetaPluginInstallationSetting">BetaPluginInstallationSetting</a>, <a href="https://pkg.go.dev/builtin#error">error</a>)</code>
- <code title="get /v1/organizations/plugins/{plugin_id}/installation_settings">client.Beta.Organization.Plugins.InstallationSettings.<a href="https://pkg.go.dev/github.com/anthropics/anthropic-sdk-go/v2#BetaOrganizationPluginInstallationSettingService.List">List</a>(ctx <a href="https://pkg.go.dev/context">context</a>.<a href="https://pkg.go.dev/context#Context">Context</a>, pluginID <a href="https://pkg.go.dev/builtin#string">string</a>, params <a href="https://pkg.go.dev/github.com/anthropics/anthropic-sdk-go/v2">anthropic</a>.<a href="https://pkg.go.dev/github.com/anthropics/anthropic-sdk-go/v2#BetaOrganizationPluginInstallationSettingListParams">BetaOrganizationPluginInstallationSettingListParams</a>) (\*<a href="https://pkg.go.dev/github.com/anthropics/anthropic-sdk-go/v2/packages/pagination">pagination</a>.<a href="https://pkg.go.dev/github.com/anthropics/anthropic-sdk-go/v2/packages/pagination#PageCursor">PageCursor</a>[<a href="https://pkg.go.dev/github.com/anthropics/anthropic-sdk-go/v2">anthropic</a>.<a href="https://pkg.go.dev/github.com/anthropics/anthropic-sdk-go/v2#BetaPluginInstallationSetting">BetaPluginInstallationSetting</a>], <a href="https://pkg.go.dev/builtin#error">error</a>)</code>
- <code title="delete /v1/organizations/plugins/{plugin_id}/installation_settings/{target}">client.Beta.Organization.Plugins.InstallationSettings.<a href="https://pkg.go.dev/github.com/anthropics/anthropic-sdk-go/v2#BetaOrganizationPluginInstallationSettingService.Remove">Remove</a>(ctx <a href="https://pkg.go.dev/context">context</a>.<a href="https://pkg.go.dev/context#Context">Context</a>, target <a href="https://pkg.go.dev/builtin#string">string</a>, params <a href="https://pkg.go.dev/github.com/anthropics/anthropic-sdk-go/v2">anthropic</a>.<a href="https://pkg.go.dev/github.com/anthropics/anthropic-sdk-go/v2#BetaOrganizationPluginInstallationSettingRemoveParams">BetaOrganizationPluginInstallationSettingRemoveParams</a>) (\*<a href="https://pkg.go.dev/github.com/anthropics/anthropic-sdk-go/v2">anthropic</a>.<a href="https://pkg.go.dev/github.com/anthropics/anthropic-sdk-go/v2#BetaDeletedPluginInstallationSetting">BetaDeletedPluginInstallationSetting</a>, <a href="https://pkg.go.dev/builtin#error">error</a>)</code>

#### Shares

Response Types:

- <a href="https://pkg.go.dev/github.com/anthropics/anthropic-sdk-go/v2">anthropic</a>.<a href="https://pkg.go.dev/github.com/anthropics/anthropic-sdk-go/v2#BetaPluginShare">BetaPluginShare</a>

Methods:

- <code title="get /v1/organizations/plugins/{plugin_id}/shares">client.Beta.Organization.Plugins.Shares.<a href="https://pkg.go.dev/github.com/anthropics/anthropic-sdk-go/v2#BetaOrganizationPluginShareService.List">List</a>(ctx <a href="https://pkg.go.dev/context">context</a>.<a href="https://pkg.go.dev/context#Context">Context</a>, pluginID <a href="https://pkg.go.dev/builtin#string">string</a>, params <a href="https://pkg.go.dev/github.com/anthropics/anthropic-sdk-go/v2">anthropic</a>.<a href="https://pkg.go.dev/github.com/anthropics/anthropic-sdk-go/v2#BetaOrganizationPluginShareListParams">BetaOrganizationPluginShareListParams</a>) (\*<a href="https://pkg.go.dev/github.com/anthropics/anthropic-sdk-go/v2/packages/pagination">pagination</a>.<a href="https://pkg.go.dev/github.com/anthropics/anthropic-sdk-go/v2/packages/pagination#PageCursor">PageCursor</a>[<a href="https://pkg.go.dev/github.com/anthropics/anthropic-sdk-go/v2">anthropic</a>.<a href="https://pkg.go.dev/github.com/anthropics/anthropic-sdk-go/v2#BetaPluginShare">BetaPluginShare</a>], <a href="https://pkg.go.dev/builtin#error">error</a>)</code>

### PluginMarketplaces

Params Types:

- <a href="https://pkg.go.dev/github.com/anthropics/anthropic-sdk-go/v2">anthropic</a>.<a href="https://pkg.go.dev/github.com/anthropics/anthropic-sdk-go/v2#BetaPluginMarketplaceSource">BetaPluginMarketplaceSource</a>

Response Types:

- <a href="https://pkg.go.dev/github.com/anthropics/anthropic-sdk-go/v2">anthropic</a>.<a href="https://pkg.go.dev/github.com/anthropics/anthropic-sdk-go/v2#BetaPluginMarketplace">BetaPluginMarketplace</a>
- <a href="https://pkg.go.dev/github.com/anthropics/anthropic-sdk-go/v2">anthropic</a>.<a href="https://pkg.go.dev/github.com/anthropics/anthropic-sdk-go/v2#BetaPluginMarketplaceSource">BetaPluginMarketplaceSource</a>
- <a href="https://pkg.go.dev/github.com/anthropics/anthropic-sdk-go/v2">anthropic</a>.<a href="https://pkg.go.dev/github.com/anthropics/anthropic-sdk-go/v2#BetaPluginMarketplaceValidationPluginErrorObject">BetaPluginMarketplaceValidationPluginErrorObject</a>
- <a href="https://pkg.go.dev/github.com/anthropics/anthropic-sdk-go/v2">anthropic</a>.<a href="https://pkg.go.dev/github.com/anthropics/anthropic-sdk-go/v2#BetaPluginMarketplaceValidationPluginWarning">BetaPluginMarketplaceValidationPluginWarning</a>
- <a href="https://pkg.go.dev/github.com/anthropics/anthropic-sdk-go/v2">anthropic</a>.<a href="https://pkg.go.dev/github.com/anthropics/anthropic-sdk-go/v2#BetaPluginMarketplaceValidationPluginWarnings">BetaPluginMarketplaceValidationPluginWarnings</a>
- <a href="https://pkg.go.dev/github.com/anthropics/anthropic-sdk-go/v2">anthropic</a>.<a href="https://pkg.go.dev/github.com/anthropics/anthropic-sdk-go/v2#BetaPluginMarketplaceValidationReport">BetaPluginMarketplaceValidationReport</a>

Methods:

- <code title="get /v1/organizations/plugin_marketplaces/{marketplace_id}">client.Beta.Organization.PluginMarketplaces.<a href="https://pkg.go.dev/github.com/anthropics/anthropic-sdk-go/v2#BetaOrganizationPluginMarketplaceService.Get">Get</a>(ctx <a href="https://pkg.go.dev/context">context</a>.<a href="https://pkg.go.dev/context#Context">Context</a>, marketplaceID <a href="https://pkg.go.dev/builtin#string">string</a>, params <a href="https://pkg.go.dev/github.com/anthropics/anthropic-sdk-go/v2">anthropic</a>.<a href="https://pkg.go.dev/github.com/anthropics/anthropic-sdk-go/v2#BetaOrganizationPluginMarketplaceGetParams">BetaOrganizationPluginMarketplaceGetParams</a>) (\*<a href="https://pkg.go.dev/github.com/anthropics/anthropic-sdk-go/v2">anthropic</a>.<a href="https://pkg.go.dev/github.com/anthropics/anthropic-sdk-go/v2#BetaPluginMarketplace">BetaPluginMarketplace</a>, <a href="https://pkg.go.dev/builtin#error">error</a>)</code>
- <code title="post /v1/organizations/plugin_marketplaces/{marketplace_id}">client.Beta.Organization.PluginMarketplaces.<a href="https://pkg.go.dev/github.com/anthropics/anthropic-sdk-go/v2#BetaOrganizationPluginMarketplaceService.Update">Update</a>(ctx <a href="https://pkg.go.dev/context">context</a>.<a href="https://pkg.go.dev/context#Context">Context</a>, marketplaceID <a href="https://pkg.go.dev/builtin#string">string</a>, params <a href="https://pkg.go.dev/github.com/anthropics/anthropic-sdk-go/v2">anthropic</a>.<a href="https://pkg.go.dev/github.com/anthropics/anthropic-sdk-go/v2#BetaOrganizationPluginMarketplaceUpdateParams">BetaOrganizationPluginMarketplaceUpdateParams</a>) (\*<a href="https://pkg.go.dev/github.com/anthropics/anthropic-sdk-go/v2">anthropic</a>.<a href="https://pkg.go.dev/github.com/anthropics/anthropic-sdk-go/v2#BetaPluginMarketplace">BetaPluginMarketplace</a>, <a href="https://pkg.go.dev/builtin#error">error</a>)</code>
- <code title="get /v1/organizations/plugin_marketplaces">client.Beta.Organization.PluginMarketplaces.<a href="https://pkg.go.dev/github.com/anthropics/anthropic-sdk-go/v2#BetaOrganizationPluginMarketplaceService.List">List</a>(ctx <a href="https://pkg.go.dev/context">context</a>.<a href="https://pkg.go.dev/context#Context">Context</a>, params <a href="https://pkg.go.dev/github.com/anthropics/anthropic-sdk-go/v2">anthropic</a>.<a href="https://pkg.go.dev/github.com/anthropics/anthropic-sdk-go/v2#BetaOrganizationPluginMarketplaceListParams">BetaOrganizationPluginMarketplaceListParams</a>) (\*<a href="https://pkg.go.dev/github.com/anthropics/anthropic-sdk-go/v2/packages/pagination">pagination</a>.<a href="https://pkg.go.dev/github.com/anthropics/anthropic-sdk-go/v2/packages/pagination#PageCursor">PageCursor</a>[<a href="https://pkg.go.dev/github.com/anthropics/anthropic-sdk-go/v2">anthropic</a>.<a href="https://pkg.go.dev/github.com/anthropics/anthropic-sdk-go/v2#BetaPluginMarketplace">BetaPluginMarketplace</a>], <a href="https://pkg.go.dev/builtin#error">error</a>)</code>
- <code title="post /v1/organizations/plugin_marketplaces/validate_archive">client.Beta.Organization.PluginMarketplaces.<a href="https://pkg.go.dev/github.com/anthropics/anthropic-sdk-go/v2#BetaOrganizationPluginMarketplaceService.ValidateArchive">ValidateArchive</a>(ctx <a href="https://pkg.go.dev/context">context</a>.<a href="https://pkg.go.dev/context#Context">Context</a>, params <a href="https://pkg.go.dev/github.com/anthropics/anthropic-sdk-go/v2">anthropic</a>.<a href="https://pkg.go.dev/github.com/anthropics/anthropic-sdk-go/v2#BetaOrganizationPluginMarketplaceValidateArchiveParams">BetaOrganizationPluginMarketplaceValidateArchiveParams</a>) (\*<a href="https://pkg.go.dev/github.com/anthropics/anthropic-sdk-go/v2">anthropic</a>.<a href="https://pkg.go.dev/github.com/anthropics/anthropic-sdk-go/v2#BetaPluginMarketplaceValidationReport">BetaPluginMarketplaceValidationReport</a>, <a href="https://pkg.go.dev/builtin#error">error</a>)</code>
- <code title="post /v1/organizations/plugin_marketplaces/validate_repository">client.Beta.Organization.PluginMarketplaces.<a href="https://pkg.go.dev/github.com/anthropics/anthropic-sdk-go/v2#BetaOrganizationPluginMarketplaceService.ValidateRepository">ValidateRepository</a>(ctx <a href="https://pkg.go.dev/context">context</a>.<a href="https://pkg.go.dev/context#Context">Context</a>, params <a href="https://pkg.go.dev/github.com/anthropics/anthropic-sdk-go/v2">anthropic</a>.<a href="https://pkg.go.dev/github.com/anthropics/anthropic-sdk-go/v2#BetaOrganizationPluginMarketplaceValidateRepositoryParams">BetaOrganizationPluginMarketplaceValidateRepositoryParams</a>) (\*<a href="https://pkg.go.dev/github.com/anthropics/anthropic-sdk-go/v2">anthropic</a>.<a href="https://pkg.go.dev/github.com/anthropics/anthropic-sdk-go/v2#BetaPluginMarketplaceValidationReport">BetaPluginMarketplaceValidationReport</a>, <a href="https://pkg.go.dev/builtin#error">error</a>)</code>

### Academy

#### Enrollments

Response Types:

- <a href="https://pkg.go.dev/github.com/anthropics/anthropic-sdk-go/v2">anthropic</a>.<a href="https://pkg.go.dev/github.com/anthropics/anthropic-sdk-go/v2#BetaAcademyEnrollment">BetaAcademyEnrollment</a>
- <a href="https://pkg.go.dev/github.com/anthropics/anthropic-sdk-go/v2">anthropic</a>.<a href="https://pkg.go.dev/github.com/anthropics/anthropic-sdk-go/v2#BetaAcademyEnrollmentActorUnion">BetaAcademyEnrollmentActorUnion</a>
- <a href="https://pkg.go.dev/github.com/anthropics/anthropic-sdk-go/v2">anthropic</a>.<a href="https://pkg.go.dev/github.com/anthropics/anthropic-sdk-go/v2#BetaAcademyEnrollmentCompletedStatus">BetaAcademyEnrollmentCompletedStatus</a>
- <a href="https://pkg.go.dev/github.com/anthropics/anthropic-sdk-go/v2">anthropic</a>.<a href="https://pkg.go.dev/github.com/anthropics/anthropic-sdk-go/v2#BetaAcademyEnrollmentEnrolledStatus">BetaAcademyEnrollmentEnrolledStatus</a>
- <a href="https://pkg.go.dev/github.com/anthropics/anthropic-sdk-go/v2">anthropic</a>.<a href="https://pkg.go.dev/github.com/anthropics/anthropic-sdk-go/v2#BetaAcademyEnrollmentInProgressStatus">BetaAcademyEnrollmentInProgressStatus</a>
- <a href="https://pkg.go.dev/github.com/anthropics/anthropic-sdk-go/v2">anthropic</a>.<a href="https://pkg.go.dev/github.com/anthropics/anthropic-sdk-go/v2#BetaAcademyEnrollmentStatusUnion">BetaAcademyEnrollmentStatusUnion</a>
- <a href="https://pkg.go.dev/github.com/anthropics/anthropic-sdk-go/v2">anthropic</a>.<a href="https://pkg.go.dev/github.com/anthropics/anthropic-sdk-go/v2#BetaAcademyEnrollmentUserActor">BetaAcademyEnrollmentUserActor</a>
- <a href="https://pkg.go.dev/github.com/anthropics/anthropic-sdk-go/v2">anthropic</a>.<a href="https://pkg.go.dev/github.com/anthropics/anthropic-sdk-go/v2#BetaAcademyEnrollmentWithdrawnStatus">BetaAcademyEnrollmentWithdrawnStatus</a>

Methods:

- <code title="get /v1/organizations/academy/enrollments">client.Beta.Organization.Academy.Enrollments.<a href="https://pkg.go.dev/github.com/anthropics/anthropic-sdk-go/v2#BetaOrganizationAcademyEnrollmentService.List">List</a>(ctx <a href="https://pkg.go.dev/context">context</a>.<a href="https://pkg.go.dev/context#Context">Context</a>, params <a href="https://pkg.go.dev/github.com/anthropics/anthropic-sdk-go/v2">anthropic</a>.<a href="https://pkg.go.dev/github.com/anthropics/anthropic-sdk-go/v2#BetaOrganizationAcademyEnrollmentListParams">BetaOrganizationAcademyEnrollmentListParams</a>) (\*<a href="https://pkg.go.dev/github.com/anthropics/anthropic-sdk-go/v2/packages/pagination">pagination</a>.<a href="https://pkg.go.dev/github.com/anthropics/anthropic-sdk-go/v2/packages/pagination#PageCursor">PageCursor</a>[<a href="https://pkg.go.dev/github.com/anthropics/anthropic-sdk-go/v2">anthropic</a>.<a href="https://pkg.go.dev/github.com/anthropics/anthropic-sdk-go/v2#BetaAcademyEnrollment">BetaAcademyEnrollment</a>], <a href="https://pkg.go.dev/builtin#error">error</a>)</code>

### Connectors

Response Types:

- <a href="https://pkg.go.dev/github.com/anthropics/anthropic-sdk-go/v2">anthropic</a>.<a href="https://pkg.go.dev/github.com/anthropics/anthropic-sdk-go/v2#BetaConnector">BetaConnector</a>
- <a href="https://pkg.go.dev/github.com/anthropics/anthropic-sdk-go/v2">anthropic</a>.<a href="https://pkg.go.dev/github.com/anthropics/anthropic-sdk-go/v2#BetaConnectorAPIActor">BetaConnectorAPIActor</a>
- <a href="https://pkg.go.dev/github.com/anthropics/anthropic-sdk-go/v2">anthropic</a>.<a href="https://pkg.go.dev/github.com/anthropics/anthropic-sdk-go/v2#BetaConnectorPreviouslyRemovedErrorDetails">BetaConnectorPreviouslyRemovedErrorDetails</a>
- <a href="https://pkg.go.dev/github.com/anthropics/anthropic-sdk-go/v2">anthropic</a>.<a href="https://pkg.go.dev/github.com/anthropics/anthropic-sdk-go/v2#BetaConnectorRequiresSetupErrorDetails">BetaConnectorRequiresSetupErrorDetails</a>
- <a href="https://pkg.go.dev/github.com/anthropics/anthropic-sdk-go/v2">anthropic</a>.<a href="https://pkg.go.dev/github.com/anthropics/anthropic-sdk-go/v2#BetaConnectorSystemActor">BetaConnectorSystemActor</a>
- <a href="https://pkg.go.dev/github.com/anthropics/anthropic-sdk-go/v2">anthropic</a>.<a href="https://pkg.go.dev/github.com/anthropics/anthropic-sdk-go/v2#BetaConnectorToolPolicy">BetaConnectorToolPolicy</a>
- <a href="https://pkg.go.dev/github.com/anthropics/anthropic-sdk-go/v2">anthropic</a>.<a href="https://pkg.go.dev/github.com/anthropics/anthropic-sdk-go/v2#BetaConnectorUnavailableErrorDetails">BetaConnectorUnavailableErrorDetails</a>
- <a href="https://pkg.go.dev/github.com/anthropics/anthropic-sdk-go/v2">anthropic</a>.<a href="https://pkg.go.dev/github.com/anthropics/anthropic-sdk-go/v2#BetaConnectorUserActor">BetaConnectorUserActor</a>
- <a href="https://pkg.go.dev/github.com/anthropics/anthropic-sdk-go/v2">anthropic</a>.<a href="https://pkg.go.dev/github.com/anthropics/anthropic-sdk-go/v2#BetaDirectoryConnector">BetaDirectoryConnector</a>
- <a href="https://pkg.go.dev/github.com/anthropics/anthropic-sdk-go/v2">anthropic</a>.<a href="https://pkg.go.dev/github.com/anthropics/anthropic-sdk-go/v2#BetaTooManyConnectorsErrorDetails">BetaTooManyConnectorsErrorDetails</a>

Methods:

- <code title="get /v1/organizations/connectors/{connector_id}">client.Beta.Organization.Connectors.<a href="https://pkg.go.dev/github.com/anthropics/anthropic-sdk-go/v2#BetaOrganizationConnectorService.Get">Get</a>(ctx <a href="https://pkg.go.dev/context">context</a>.<a href="https://pkg.go.dev/context#Context">Context</a>, connectorID <a href="https://pkg.go.dev/builtin#string">string</a>, params <a href="https://pkg.go.dev/github.com/anthropics/anthropic-sdk-go/v2">anthropic</a>.<a href="https://pkg.go.dev/github.com/anthropics/anthropic-sdk-go/v2#BetaOrganizationConnectorGetParams">BetaOrganizationConnectorGetParams</a>) (\*<a href="https://pkg.go.dev/github.com/anthropics/anthropic-sdk-go/v2">anthropic</a>.<a href="https://pkg.go.dev/github.com/anthropics/anthropic-sdk-go/v2#BetaConnector">BetaConnector</a>, <a href="https://pkg.go.dev/builtin#error">error</a>)</code>
- <code title="get /v1/organizations/connectors">client.Beta.Organization.Connectors.<a href="https://pkg.go.dev/github.com/anthropics/anthropic-sdk-go/v2#BetaOrganizationConnectorService.List">List</a>(ctx <a href="https://pkg.go.dev/context">context</a>.<a href="https://pkg.go.dev/context#Context">Context</a>, params <a href="https://pkg.go.dev/github.com/anthropics/anthropic-sdk-go/v2">anthropic</a>.<a href="https://pkg.go.dev/github.com/anthropics/anthropic-sdk-go/v2#BetaOrganizationConnectorListParams">BetaOrganizationConnectorListParams</a>) (\*<a href="https://pkg.go.dev/github.com/anthropics/anthropic-sdk-go/v2/packages/pagination">pagination</a>.<a href="https://pkg.go.dev/github.com/anthropics/anthropic-sdk-go/v2/packages/pagination#PageCursor">PageCursor</a>[<a href="https://pkg.go.dev/github.com/anthropics/anthropic-sdk-go/v2">anthropic</a>.<a href="https://pkg.go.dev/github.com/anthropics/anthropic-sdk-go/v2#BetaConnector">BetaConnector</a>], <a href="https://pkg.go.dev/builtin#error">error</a>)</code>

#### RBACRoles

Response Types:

- <a href="https://pkg.go.dev/github.com/anthropics/anthropic-sdk-go/v2">anthropic</a>.<a href="https://pkg.go.dev/github.com/anthropics/anthropic-sdk-go/v2#BetaConnectorRBACRole">BetaConnectorRBACRole</a>

Methods:

- <code title="get /v1/organizations/connectors/{connector_id}/rbac_roles">client.Beta.Organization.Connectors.RBACRoles.<a href="https://pkg.go.dev/github.com/anthropics/anthropic-sdk-go/v2#BetaOrganizationConnectorRBACRoleService.List">List</a>(ctx <a href="https://pkg.go.dev/context">context</a>.<a href="https://pkg.go.dev/context#Context">Context</a>, connectorID <a href="https://pkg.go.dev/builtin#string">string</a>, params <a href="https://pkg.go.dev/github.com/anthropics/anthropic-sdk-go/v2">anthropic</a>.<a href="https://pkg.go.dev/github.com/anthropics/anthropic-sdk-go/v2#BetaOrganizationConnectorRBACRoleListParams">BetaOrganizationConnectorRBACRoleListParams</a>) (\*<a href="https://pkg.go.dev/github.com/anthropics/anthropic-sdk-go/v2/packages/pagination">pagination</a>.<a href="https://pkg.go.dev/github.com/anthropics/anthropic-sdk-go/v2/packages/pagination#PageCursor">PageCursor</a>[<a href="https://pkg.go.dev/github.com/anthropics/anthropic-sdk-go/v2">anthropic</a>.<a href="https://pkg.go.dev/github.com/anthropics/anthropic-sdk-go/v2#BetaConnectorRBACRole">BetaConnectorRBACRole</a>], <a href="https://pkg.go.dev/builtin#error">error</a>)</code>

### ConnectorRequests

Params Types:

- <a href="https://pkg.go.dev/github.com/anthropics/anthropic-sdk-go/v2">anthropic</a>.<a href="https://pkg.go.dev/github.com/anthropics/anthropic-sdk-go/v2#BetaConnectorRequestStatus">BetaConnectorRequestStatus</a>

Response Types:

- <a href="https://pkg.go.dev/github.com/anthropics/anthropic-sdk-go/v2">anthropic</a>.<a href="https://pkg.go.dev/github.com/anthropics/anthropic-sdk-go/v2#BetaConnectorRequest">BetaConnectorRequest</a>
- <a href="https://pkg.go.dev/github.com/anthropics/anthropic-sdk-go/v2">anthropic</a>.<a href="https://pkg.go.dev/github.com/anthropics/anthropic-sdk-go/v2#BetaConnectorRequestApprovedErrorDetails">BetaConnectorRequestApprovedErrorDetails</a>
- <a href="https://pkg.go.dev/github.com/anthropics/anthropic-sdk-go/v2">anthropic</a>.<a href="https://pkg.go.dev/github.com/anthropics/anthropic-sdk-go/v2#BetaConnectorRequestDeniedErrorDetails">BetaConnectorRequestDeniedErrorDetails</a>
- <a href="https://pkg.go.dev/github.com/anthropics/anthropic-sdk-go/v2">anthropic</a>.<a href="https://pkg.go.dev/github.com/anthropics/anthropic-sdk-go/v2#BetaConnectorRequestResolvedByUnion">BetaConnectorRequestResolvedByUnion</a>
- <a href="https://pkg.go.dev/github.com/anthropics/anthropic-sdk-go/v2">anthropic</a>.<a href="https://pkg.go.dev/github.com/anthropics/anthropic-sdk-go/v2#BetaConnectorRequestStatus">BetaConnectorRequestStatus</a>
- <a href="https://pkg.go.dev/github.com/anthropics/anthropic-sdk-go/v2">anthropic</a>.<a href="https://pkg.go.dev/github.com/anthropics/anthropic-sdk-go/v2#BetaTooManyConnectorRequestsErrorDetails">BetaTooManyConnectorRequestsErrorDetails</a>

Methods:

- <code title="get /v1/organizations/connector_requests/{directory_connector_id}">client.Beta.Organization.ConnectorRequests.<a href="https://pkg.go.dev/github.com/anthropics/anthropic-sdk-go/v2#BetaOrganizationConnectorRequestService.Get">Get</a>(ctx <a href="https://pkg.go.dev/context">context</a>.<a href="https://pkg.go.dev/context#Context">Context</a>, directoryConnectorID <a href="https://pkg.go.dev/builtin#string">string</a>, params <a href="https://pkg.go.dev/github.com/anthropics/anthropic-sdk-go/v2">anthropic</a>.<a href="https://pkg.go.dev/github.com/anthropics/anthropic-sdk-go/v2#BetaOrganizationConnectorRequestGetParams">BetaOrganizationConnectorRequestGetParams</a>) (\*<a href="https://pkg.go.dev/github.com/anthropics/anthropic-sdk-go/v2">anthropic</a>.<a href="https://pkg.go.dev/github.com/anthropics/anthropic-sdk-go/v2#BetaConnectorRequest">BetaConnectorRequest</a>, <a href="https://pkg.go.dev/builtin#error">error</a>)</code>
- <code title="get /v1/organizations/connector_requests">client.Beta.Organization.ConnectorRequests.<a href="https://pkg.go.dev/github.com/anthropics/anthropic-sdk-go/v2#BetaOrganizationConnectorRequestService.List">List</a>(ctx <a href="https://pkg.go.dev/context">context</a>.<a href="https://pkg.go.dev/context#Context">Context</a>, params <a href="https://pkg.go.dev/github.com/anthropics/anthropic-sdk-go/v2">anthropic</a>.<a href="https://pkg.go.dev/github.com/anthropics/anthropic-sdk-go/v2#BetaOrganizationConnectorRequestListParams">BetaOrganizationConnectorRequestListParams</a>) (\*<a href="https://pkg.go.dev/github.com/anthropics/anthropic-sdk-go/v2/packages/pagination">pagination</a>.<a href="https://pkg.go.dev/github.com/anthropics/anthropic-sdk-go/v2/packages/pagination#PageCursor">PageCursor</a>[<a href="https://pkg.go.dev/github.com/anthropics/anthropic-sdk-go/v2">anthropic</a>.<a href="https://pkg.go.dev/github.com/anthropics/anthropic-sdk-go/v2#BetaConnectorRequest">BetaConnectorRequest</a>], <a href="https://pkg.go.dev/builtin#error">error</a>)</code>
- <code title="post /v1/organizations/connector_requests/{directory_connector_id}/approve">client.Beta.Organization.ConnectorRequests.<a href="https://pkg.go.dev/github.com/anthropics/anthropic-sdk-go/v2#BetaOrganizationConnectorRequestService.Approve">Approve</a>(ctx <a href="https://pkg.go.dev/context">context</a>.<a href="https://pkg.go.dev/context#Context">Context</a>, directoryConnectorID <a href="https://pkg.go.dev/builtin#string">string</a>, body <a href="https://pkg.go.dev/github.com/anthropics/anthropic-sdk-go/v2">anthropic</a>.<a href="https://pkg.go.dev/github.com/anthropics/anthropic-sdk-go/v2#BetaOrganizationConnectorRequestApproveParams">BetaOrganizationConnectorRequestApproveParams</a>) (\*<a href="https://pkg.go.dev/github.com/anthropics/anthropic-sdk-go/v2">anthropic</a>.<a href="https://pkg.go.dev/github.com/anthropics/anthropic-sdk-go/v2#BetaConnectorRequest">BetaConnectorRequest</a>, <a href="https://pkg.go.dev/builtin#error">error</a>)</code>
- <code title="post /v1/organizations/connector_requests/{directory_connector_id}/deny">client.Beta.Organization.ConnectorRequests.<a href="https://pkg.go.dev/github.com/anthropics/anthropic-sdk-go/v2#BetaOrganizationConnectorRequestService.Deny">Deny</a>(ctx <a href="https://pkg.go.dev/context">context</a>.<a href="https://pkg.go.dev/context#Context">Context</a>, directoryConnectorID <a href="https://pkg.go.dev/builtin#string">string</a>, params <a href="https://pkg.go.dev/github.com/anthropics/anthropic-sdk-go/v2">anthropic</a>.<a href="https://pkg.go.dev/github.com/anthropics/anthropic-sdk-go/v2#BetaOrganizationConnectorRequestDenyParams">BetaOrganizationConnectorRequestDenyParams</a>) (\*<a href="https://pkg.go.dev/github.com/anthropics/anthropic-sdk-go/v2">anthropic</a>.<a href="https://pkg.go.dev/github.com/anthropics/anthropic-sdk-go/v2#BetaConnectorRequest">BetaConnectorRequest</a>, <a href="https://pkg.go.dev/builtin#error">error</a>)</code>

#### Requesters

Response Types:

- <a href="https://pkg.go.dev/github.com/anthropics/anthropic-sdk-go/v2">anthropic</a>.<a href="https://pkg.go.dev/github.com/anthropics/anthropic-sdk-go/v2#BetaConnectorRequestRequester">BetaConnectorRequestRequester</a>

Methods:

- <code title="get /v1/organizations/connector_requests/{directory_connector_id}/requesters">client.Beta.Organization.ConnectorRequests.Requesters.<a href="https://pkg.go.dev/github.com/anthropics/anthropic-sdk-go/v2#BetaOrganizationConnectorRequestRequesterService.List">List</a>(ctx <a href="https://pkg.go.dev/context">context</a>.<a href="https://pkg.go.dev/context#Context">Context</a>, directoryConnectorID <a href="https://pkg.go.dev/builtin#string">string</a>, params <a href="https://pkg.go.dev/github.com/anthropics/anthropic-sdk-go/v2">anthropic</a>.<a href="https://pkg.go.dev/github.com/anthropics/anthropic-sdk-go/v2#BetaOrganizationConnectorRequestRequesterListParams">BetaOrganizationConnectorRequestRequesterListParams</a>) (\*<a href="https://pkg.go.dev/github.com/anthropics/anthropic-sdk-go/v2/packages/pagination">pagination</a>.<a href="https://pkg.go.dev/github.com/anthropics/anthropic-sdk-go/v2/packages/pagination#PageCursor">PageCursor</a>[<a href="https://pkg.go.dev/github.com/anthropics/anthropic-sdk-go/v2">anthropic</a>.<a href="https://pkg.go.dev/github.com/anthropics/anthropic-sdk-go/v2#BetaConnectorRequestRequester">BetaConnectorRequestRequester</a>], <a href="https://pkg.go.dev/builtin#error">error</a>)</code>

### ConnectorRequestBlocks

Response Types:

- <a href="https://pkg.go.dev/github.com/anthropics/anthropic-sdk-go/v2">anthropic</a>.<a href="https://pkg.go.dev/github.com/anthropics/anthropic-sdk-go/v2#BetaBlockNotRecordedErrorDetails">BetaBlockNotRecordedErrorDetails</a>
- <a href="https://pkg.go.dev/github.com/anthropics/anthropic-sdk-go/v2">anthropic</a>.<a href="https://pkg.go.dev/github.com/anthropics/anthropic-sdk-go/v2#BetaBlockNotRemovedErrorDetails">BetaBlockNotRemovedErrorDetails</a>
- <a href="https://pkg.go.dev/github.com/anthropics/anthropic-sdk-go/v2">anthropic</a>.<a href="https://pkg.go.dev/github.com/anthropics/anthropic-sdk-go/v2#BetaConnectorRequestBlock">BetaConnectorRequestBlock</a>
- <a href="https://pkg.go.dev/github.com/anthropics/anthropic-sdk-go/v2">anthropic</a>.<a href="https://pkg.go.dev/github.com/anthropics/anthropic-sdk-go/v2#BetaDeletedConnectorRequestBlock">BetaDeletedConnectorRequestBlock</a>

Methods:

- <code title="get /v1/organizations/connector_request_blocks/{directory_connector_id}">client.Beta.Organization.ConnectorRequestBlocks.<a href="https://pkg.go.dev/github.com/anthropics/anthropic-sdk-go/v2#BetaOrganizationConnectorRequestBlockService.Get">Get</a>(ctx <a href="https://pkg.go.dev/context">context</a>.<a href="https://pkg.go.dev/context#Context">Context</a>, directoryConnectorID <a href="https://pkg.go.dev/builtin#string">string</a>, params <a href="https://pkg.go.dev/github.com/anthropics/anthropic-sdk-go/v2">anthropic</a>.<a href="https://pkg.go.dev/github.com/anthropics/anthropic-sdk-go/v2#BetaOrganizationConnectorRequestBlockGetParams">BetaOrganizationConnectorRequestBlockGetParams</a>) (\*<a href="https://pkg.go.dev/github.com/anthropics/anthropic-sdk-go/v2">anthropic</a>.<a href="https://pkg.go.dev/github.com/anthropics/anthropic-sdk-go/v2#BetaConnectorRequestBlock">BetaConnectorRequestBlock</a>, <a href="https://pkg.go.dev/builtin#error">error</a>)</code>
- <code title="get /v1/organizations/connector_request_blocks">client.Beta.Organization.ConnectorRequestBlocks.<a href="https://pkg.go.dev/github.com/anthropics/anthropic-sdk-go/v2#BetaOrganizationConnectorRequestBlockService.List">List</a>(ctx <a href="https://pkg.go.dev/context">context</a>.<a href="https://pkg.go.dev/context#Context">Context</a>, params <a href="https://pkg.go.dev/github.com/anthropics/anthropic-sdk-go/v2">anthropic</a>.<a href="https://pkg.go.dev/github.com/anthropics/anthropic-sdk-go/v2#BetaOrganizationConnectorRequestBlockListParams">BetaOrganizationConnectorRequestBlockListParams</a>) (\*<a href="https://pkg.go.dev/github.com/anthropics/anthropic-sdk-go/v2/packages/pagination">pagination</a>.<a href="https://pkg.go.dev/github.com/anthropics/anthropic-sdk-go/v2/packages/pagination#PageCursor">PageCursor</a>[<a href="https://pkg.go.dev/github.com/anthropics/anthropic-sdk-go/v2">anthropic</a>.<a href="https://pkg.go.dev/github.com/anthropics/anthropic-sdk-go/v2#BetaConnectorRequestBlock">BetaConnectorRequestBlock</a>], <a href="https://pkg.go.dev/builtin#error">error</a>)</code>
- <code title="delete /v1/organizations/connector_request_blocks/{directory_connector_id}">client.Beta.Organization.ConnectorRequestBlocks.<a href="https://pkg.go.dev/github.com/anthropics/anthropic-sdk-go/v2#BetaOrganizationConnectorRequestBlockService.Delete">Delete</a>(ctx <a href="https://pkg.go.dev/context">context</a>.<a href="https://pkg.go.dev/context#Context">Context</a>, directoryConnectorID <a href="https://pkg.go.dev/builtin#string">string</a>, body <a href="https://pkg.go.dev/github.com/anthropics/anthropic-sdk-go/v2">anthropic</a>.<a href="https://pkg.go.dev/github.com/anthropics/anthropic-sdk-go/v2#BetaOrganizationConnectorRequestBlockDeleteParams">BetaOrganizationConnectorRequestBlockDeleteParams</a>) (\*<a href="https://pkg.go.dev/github.com/anthropics/anthropic-sdk-go/v2">anthropic</a>.<a href="https://pkg.go.dev/github.com/anthropics/anthropic-sdk-go/v2#BetaDeletedConnectorRequestBlock">BetaDeletedConnectorRequestBlock</a>, <a href="https://pkg.go.dev/builtin#error">error</a>)</code>
- <code title="post /v1/organizations/connector_request_blocks/{directory_connector_id}">client.Beta.Organization.ConnectorRequestBlocks.<a href="https://pkg.go.dev/github.com/anthropics/anthropic-sdk-go/v2#BetaOrganizationConnectorRequestBlockService.Set">Set</a>(ctx <a href="https://pkg.go.dev/context">context</a>.<a href="https://pkg.go.dev/context#Context">Context</a>, directoryConnectorID <a href="https://pkg.go.dev/builtin#string">string</a>, body <a href="https://pkg.go.dev/github.com/anthropics/anthropic-sdk-go/v2">anthropic</a>.<a href="https://pkg.go.dev/github.com/anthropics/anthropic-sdk-go/v2#BetaOrganizationConnectorRequestBlockSetParams">BetaOrganizationConnectorRequestBlockSetParams</a>) (\*<a href="https://pkg.go.dev/github.com/anthropics/anthropic-sdk-go/v2">anthropic</a>.<a href="https://pkg.go.dev/github.com/anthropics/anthropic-sdk-go/v2#BetaConnectorRequestBlock">BetaConnectorRequestBlock</a>, <a href="https://pkg.go.dev/builtin#error">error</a>)</code>

### TelemetryDestinations

Params Types:

- <a href="https://pkg.go.dev/github.com/anthropics/anthropic-sdk-go/v2">anthropic</a>.<a href="https://pkg.go.dev/github.com/anthropics/anthropic-sdk-go/v2#BetaTelemetryDestinationContentMode">BetaTelemetryDestinationContentMode</a>
- <a href="https://pkg.go.dev/github.com/anthropics/anthropic-sdk-go/v2">anthropic</a>.<a href="https://pkg.go.dev/github.com/anthropics/anthropic-sdk-go/v2#BetaTelemetryDestinationStateDisabledParams">BetaTelemetryDestinationStateDisabledParams</a>
- <a href="https://pkg.go.dev/github.com/anthropics/anthropic-sdk-go/v2">anthropic</a>.<a href="https://pkg.go.dev/github.com/anthropics/anthropic-sdk-go/v2#BetaTelemetryDestinationStateEnabledParams">BetaTelemetryDestinationStateEnabledParams</a>
- <a href="https://pkg.go.dev/github.com/anthropics/anthropic-sdk-go/v2">anthropic</a>.<a href="https://pkg.go.dev/github.com/anthropics/anthropic-sdk-go/v2#BetaTelemetryDestinationStateParamsUnion">BetaTelemetryDestinationStateParamsUnion</a>
- <a href="https://pkg.go.dev/github.com/anthropics/anthropic-sdk-go/v2">anthropic</a>.<a href="https://pkg.go.dev/github.com/anthropics/anthropic-sdk-go/v2#BetaTelemetryDestinationTracesParams">BetaTelemetryDestinationTracesParams</a>
- <a href="https://pkg.go.dev/github.com/anthropics/anthropic-sdk-go/v2">anthropic</a>.<a href="https://pkg.go.dev/github.com/anthropics/anthropic-sdk-go/v2#BetaTelemetryDestinationWorkspacesAllParams">BetaTelemetryDestinationWorkspacesAllParams</a>
- <a href="https://pkg.go.dev/github.com/anthropics/anthropic-sdk-go/v2">anthropic</a>.<a href="https://pkg.go.dev/github.com/anthropics/anthropic-sdk-go/v2#BetaTelemetryDestinationWorkspacesExcludeParams">BetaTelemetryDestinationWorkspacesExcludeParams</a>
- <a href="https://pkg.go.dev/github.com/anthropics/anthropic-sdk-go/v2">anthropic</a>.<a href="https://pkg.go.dev/github.com/anthropics/anthropic-sdk-go/v2#BetaTelemetryDestinationWorkspacesIncludeParams">BetaTelemetryDestinationWorkspacesIncludeParams</a>
- <a href="https://pkg.go.dev/github.com/anthropics/anthropic-sdk-go/v2">anthropic</a>.<a href="https://pkg.go.dev/github.com/anthropics/anthropic-sdk-go/v2#BetaTelemetryDestinationWorkspacesParamsUnion">BetaTelemetryDestinationWorkspacesParamsUnion</a>

Response Types:

- <a href="https://pkg.go.dev/github.com/anthropics/anthropic-sdk-go/v2">anthropic</a>.<a href="https://pkg.go.dev/github.com/anthropics/anthropic-sdk-go/v2#BetaDeletedTelemetryDestination">BetaDeletedTelemetryDestination</a>
- <a href="https://pkg.go.dev/github.com/anthropics/anthropic-sdk-go/v2">anthropic</a>.<a href="https://pkg.go.dev/github.com/anthropics/anthropic-sdk-go/v2#BetaTelemetryDestination">BetaTelemetryDestination</a>
- <a href="https://pkg.go.dev/github.com/anthropics/anthropic-sdk-go/v2">anthropic</a>.<a href="https://pkg.go.dev/github.com/anthropics/anthropic-sdk-go/v2#BetaTelemetryDestinationContentMode">BetaTelemetryDestinationContentMode</a>
- <a href="https://pkg.go.dev/github.com/anthropics/anthropic-sdk-go/v2">anthropic</a>.<a href="https://pkg.go.dev/github.com/anthropics/anthropic-sdk-go/v2#BetaTelemetryDestinationDeliveryHealth">BetaTelemetryDestinationDeliveryHealth</a>
- <a href="https://pkg.go.dev/github.com/anthropics/anthropic-sdk-go/v2">anthropic</a>.<a href="https://pkg.go.dev/github.com/anthropics/anthropic-sdk-go/v2#BetaTelemetryDestinationDisabledReasonUnion">BetaTelemetryDestinationDisabledReasonUnion</a>
- <a href="https://pkg.go.dev/github.com/anthropics/anthropic-sdk-go/v2">anthropic</a>.<a href="https://pkg.go.dev/github.com/anthropics/anthropic-sdk-go/v2#BetaTelemetryDestinationDisabledReasonCaller">BetaTelemetryDestinationDisabledReasonCaller</a>
- <a href="https://pkg.go.dev/github.com/anthropics/anthropic-sdk-go/v2">anthropic</a>.<a href="https://pkg.go.dev/github.com/anthropics/anthropic-sdk-go/v2#BetaTelemetryDestinationDisabledReasonInvalidAddress">BetaTelemetryDestinationDisabledReasonInvalidAddress</a>
- <a href="https://pkg.go.dev/github.com/anthropics/anthropic-sdk-go/v2">anthropic</a>.<a href="https://pkg.go.dev/github.com/anthropics/anthropic-sdk-go/v2#BetaTelemetryDestinationDisabledReasonRedirect">BetaTelemetryDestinationDisabledReasonRedirect</a>
- <a href="https://pkg.go.dev/github.com/anthropics/anthropic-sdk-go/v2">anthropic</a>.<a href="https://pkg.go.dev/github.com/anthropics/anthropic-sdk-go/v2#BetaTelemetryDestinationDisabledReasonSustainedFailure">BetaTelemetryDestinationDisabledReasonSustainedFailure</a>
- <a href="https://pkg.go.dev/github.com/anthropics/anthropic-sdk-go/v2">anthropic</a>.<a href="https://pkg.go.dev/github.com/anthropics/anthropic-sdk-go/v2#BetaTelemetryDestinationSignalDeliveryHealth">BetaTelemetryDestinationSignalDeliveryHealth</a>
- <a href="https://pkg.go.dev/github.com/anthropics/anthropic-sdk-go/v2">anthropic</a>.<a href="https://pkg.go.dev/github.com/anthropics/anthropic-sdk-go/v2#BetaTelemetryDestinationStateUnion">BetaTelemetryDestinationStateUnion</a>
- <a href="https://pkg.go.dev/github.com/anthropics/anthropic-sdk-go/v2">anthropic</a>.<a href="https://pkg.go.dev/github.com/anthropics/anthropic-sdk-go/v2#BetaTelemetryDestinationStateDisabled">BetaTelemetryDestinationStateDisabled</a>
- <a href="https://pkg.go.dev/github.com/anthropics/anthropic-sdk-go/v2">anthropic</a>.<a href="https://pkg.go.dev/github.com/anthropics/anthropic-sdk-go/v2#BetaTelemetryDestinationStateEnabled">BetaTelemetryDestinationStateEnabled</a>
- <a href="https://pkg.go.dev/github.com/anthropics/anthropic-sdk-go/v2">anthropic</a>.<a href="https://pkg.go.dev/github.com/anthropics/anthropic-sdk-go/v2#BetaTelemetryDestinationTestFailure">BetaTelemetryDestinationTestFailure</a>
- <a href="https://pkg.go.dev/github.com/anthropics/anthropic-sdk-go/v2">anthropic</a>.<a href="https://pkg.go.dev/github.com/anthropics/anthropic-sdk-go/v2#BetaTelemetryDestinationTestResponse">BetaTelemetryDestinationTestResponse</a>
- <a href="https://pkg.go.dev/github.com/anthropics/anthropic-sdk-go/v2">anthropic</a>.<a href="https://pkg.go.dev/github.com/anthropics/anthropic-sdk-go/v2#BetaTelemetryDestinationTestResultUnion">BetaTelemetryDestinationTestResultUnion</a>
- <a href="https://pkg.go.dev/github.com/anthropics/anthropic-sdk-go/v2">anthropic</a>.<a href="https://pkg.go.dev/github.com/anthropics/anthropic-sdk-go/v2#BetaTelemetryDestinationTestSuccess">BetaTelemetryDestinationTestSuccess</a>
- <a href="https://pkg.go.dev/github.com/anthropics/anthropic-sdk-go/v2">anthropic</a>.<a href="https://pkg.go.dev/github.com/anthropics/anthropic-sdk-go/v2#BetaTelemetryDestinationTraces">BetaTelemetryDestinationTraces</a>
- <a href="https://pkg.go.dev/github.com/anthropics/anthropic-sdk-go/v2">anthropic</a>.<a href="https://pkg.go.dev/github.com/anthropics/anthropic-sdk-go/v2#BetaTelemetryDestinationWorkspacesUnion">BetaTelemetryDestinationWorkspacesUnion</a>
- <a href="https://pkg.go.dev/github.com/anthropics/anthropic-sdk-go/v2">anthropic</a>.<a href="https://pkg.go.dev/github.com/anthropics/anthropic-sdk-go/v2#BetaTelemetryDestinationWorkspacesAll">BetaTelemetryDestinationWorkspacesAll</a>
- <a href="https://pkg.go.dev/github.com/anthropics/anthropic-sdk-go/v2">anthropic</a>.<a href="https://pkg.go.dev/github.com/anthropics/anthropic-sdk-go/v2#BetaTelemetryDestinationWorkspacesExclude">BetaTelemetryDestinationWorkspacesExclude</a>
- <a href="https://pkg.go.dev/github.com/anthropics/anthropic-sdk-go/v2">anthropic</a>.<a href="https://pkg.go.dev/github.com/anthropics/anthropic-sdk-go/v2#BetaTelemetryDestinationWorkspacesInclude">BetaTelemetryDestinationWorkspacesInclude</a>

Methods:

- <code title="post /v1/organizations/telemetry_destinations">client.Beta.Organization.TelemetryDestinations.<a href="https://pkg.go.dev/github.com/anthropics/anthropic-sdk-go/v2#BetaOrganizationTelemetryDestinationService.New">New</a>(ctx <a href="https://pkg.go.dev/context">context</a>.<a href="https://pkg.go.dev/context#Context">Context</a>, params <a href="https://pkg.go.dev/github.com/anthropics/anthropic-sdk-go/v2">anthropic</a>.<a href="https://pkg.go.dev/github.com/anthropics/anthropic-sdk-go/v2#BetaOrganizationTelemetryDestinationNewParams">BetaOrganizationTelemetryDestinationNewParams</a>) (\*<a href="https://pkg.go.dev/github.com/anthropics/anthropic-sdk-go/v2">anthropic</a>.<a href="https://pkg.go.dev/github.com/anthropics/anthropic-sdk-go/v2#BetaTelemetryDestination">BetaTelemetryDestination</a>, <a href="https://pkg.go.dev/builtin#error">error</a>)</code>
- <code title="get /v1/organizations/telemetry_destinations/{destination_id}">client.Beta.Organization.TelemetryDestinations.<a href="https://pkg.go.dev/github.com/anthropics/anthropic-sdk-go/v2#BetaOrganizationTelemetryDestinationService.Get">Get</a>(ctx <a href="https://pkg.go.dev/context">context</a>.<a href="https://pkg.go.dev/context#Context">Context</a>, destinationID <a href="https://pkg.go.dev/builtin#string">string</a>, query <a href="https://pkg.go.dev/github.com/anthropics/anthropic-sdk-go/v2">anthropic</a>.<a href="https://pkg.go.dev/github.com/anthropics/anthropic-sdk-go/v2#BetaOrganizationTelemetryDestinationGetParams">BetaOrganizationTelemetryDestinationGetParams</a>) (\*<a href="https://pkg.go.dev/github.com/anthropics/anthropic-sdk-go/v2">anthropic</a>.<a href="https://pkg.go.dev/github.com/anthropics/anthropic-sdk-go/v2#BetaTelemetryDestination">BetaTelemetryDestination</a>, <a href="https://pkg.go.dev/builtin#error">error</a>)</code>
- <code title="post /v1/organizations/telemetry_destinations/{destination_id}">client.Beta.Organization.TelemetryDestinations.<a href="https://pkg.go.dev/github.com/anthropics/anthropic-sdk-go/v2#BetaOrganizationTelemetryDestinationService.Update">Update</a>(ctx <a href="https://pkg.go.dev/context">context</a>.<a href="https://pkg.go.dev/context#Context">Context</a>, destinationID <a href="https://pkg.go.dev/builtin#string">string</a>, params <a href="https://pkg.go.dev/github.com/anthropics/anthropic-sdk-go/v2">anthropic</a>.<a href="https://pkg.go.dev/github.com/anthropics/anthropic-sdk-go/v2#BetaOrganizationTelemetryDestinationUpdateParams">BetaOrganizationTelemetryDestinationUpdateParams</a>) (\*<a href="https://pkg.go.dev/github.com/anthropics/anthropic-sdk-go/v2">anthropic</a>.<a href="https://pkg.go.dev/github.com/anthropics/anthropic-sdk-go/v2#BetaTelemetryDestination">BetaTelemetryDestination</a>, <a href="https://pkg.go.dev/builtin#error">error</a>)</code>
- <code title="get /v1/organizations/telemetry_destinations">client.Beta.Organization.TelemetryDestinations.<a href="https://pkg.go.dev/github.com/anthropics/anthropic-sdk-go/v2#BetaOrganizationTelemetryDestinationService.List">List</a>(ctx <a href="https://pkg.go.dev/context">context</a>.<a href="https://pkg.go.dev/context#Context">Context</a>, params <a href="https://pkg.go.dev/github.com/anthropics/anthropic-sdk-go/v2">anthropic</a>.<a href="https://pkg.go.dev/github.com/anthropics/anthropic-sdk-go/v2#BetaOrganizationTelemetryDestinationListParams">BetaOrganizationTelemetryDestinationListParams</a>) (\*<a href="https://pkg.go.dev/github.com/anthropics/anthropic-sdk-go/v2/packages/pagination">pagination</a>.<a href="https://pkg.go.dev/github.com/anthropics/anthropic-sdk-go/v2/packages/pagination#PageCursor">PageCursor</a>[<a href="https://pkg.go.dev/github.com/anthropics/anthropic-sdk-go/v2">anthropic</a>.<a href="https://pkg.go.dev/github.com/anthropics/anthropic-sdk-go/v2#BetaTelemetryDestination">BetaTelemetryDestination</a>], <a href="https://pkg.go.dev/builtin#error">error</a>)</code>
- <code title="delete /v1/organizations/telemetry_destinations/{destination_id}">client.Beta.Organization.TelemetryDestinations.<a href="https://pkg.go.dev/github.com/anthropics/anthropic-sdk-go/v2#BetaOrganizationTelemetryDestinationService.Delete">Delete</a>(ctx <a href="https://pkg.go.dev/context">context</a>.<a href="https://pkg.go.dev/context#Context">Context</a>, destinationID <a href="https://pkg.go.dev/builtin#string">string</a>, body <a href="https://pkg.go.dev/github.com/anthropics/anthropic-sdk-go/v2">anthropic</a>.<a href="https://pkg.go.dev/github.com/anthropics/anthropic-sdk-go/v2#BetaOrganizationTelemetryDestinationDeleteParams">BetaOrganizationTelemetryDestinationDeleteParams</a>) (\*<a href="https://pkg.go.dev/github.com/anthropics/anthropic-sdk-go/v2">anthropic</a>.<a href="https://pkg.go.dev/github.com/anthropics/anthropic-sdk-go/v2#BetaDeletedTelemetryDestination">BetaDeletedTelemetryDestination</a>, <a href="https://pkg.go.dev/builtin#error">error</a>)</code>
- <code title="post /v1/organizations/telemetry_destinations/{destination_id}/test">client.Beta.Organization.TelemetryDestinations.<a href="https://pkg.go.dev/github.com/anthropics/anthropic-sdk-go/v2#BetaOrganizationTelemetryDestinationService.Test">Test</a>(ctx <a href="https://pkg.go.dev/context">context</a>.<a href="https://pkg.go.dev/context#Context">Context</a>, destinationID <a href="https://pkg.go.dev/builtin#string">string</a>, body <a href="https://pkg.go.dev/github.com/anthropics/anthropic-sdk-go/v2">anthropic</a>.<a href="https://pkg.go.dev/github.com/anthropics/anthropic-sdk-go/v2#BetaOrganizationTelemetryDestinationTestParams">BetaOrganizationTelemetryDestinationTestParams</a>) (\*<a href="https://pkg.go.dev/github.com/anthropics/anthropic-sdk-go/v2">anthropic</a>.<a href="https://pkg.go.dev/github.com/anthropics/anthropic-sdk-go/v2#BetaTelemetryDestinationTestResponse">BetaTelemetryDestinationTestResponse</a>, <a href="https://pkg.go.dev/builtin#error">error</a>)</code>

#### Workspaces

Response Types:

- <a href="https://pkg.go.dev/github.com/anthropics/anthropic-sdk-go/v2">anthropic</a>.<a href="https://pkg.go.dev/github.com/anthropics/anthropic-sdk-go/v2#BetaDeletedTelemetryDestinationWorkspace">BetaDeletedTelemetryDestinationWorkspace</a>
- <a href="https://pkg.go.dev/github.com/anthropics/anthropic-sdk-go/v2">anthropic</a>.<a href="https://pkg.go.dev/github.com/anthropics/anthropic-sdk-go/v2#BetaTelemetryDestinationWorkspace">BetaTelemetryDestinationWorkspace</a>

Methods:

- <code title="get /v1/organizations/telemetry_destinations/{destination_id}/workspaces">client.Beta.Organization.TelemetryDestinations.Workspaces.<a href="https://pkg.go.dev/github.com/anthropics/anthropic-sdk-go/v2#BetaOrganizationTelemetryDestinationWorkspaceService.List">List</a>(ctx <a href="https://pkg.go.dev/context">context</a>.<a href="https://pkg.go.dev/context#Context">Context</a>, destinationID <a href="https://pkg.go.dev/builtin#string">string</a>, params <a href="https://pkg.go.dev/github.com/anthropics/anthropic-sdk-go/v2">anthropic</a>.<a href="https://pkg.go.dev/github.com/anthropics/anthropic-sdk-go/v2#BetaOrganizationTelemetryDestinationWorkspaceListParams">BetaOrganizationTelemetryDestinationWorkspaceListParams</a>) (\*<a href="https://pkg.go.dev/github.com/anthropics/anthropic-sdk-go/v2/packages/pagination">pagination</a>.<a href="https://pkg.go.dev/github.com/anthropics/anthropic-sdk-go/v2/packages/pagination#PageCursor">PageCursor</a>[<a href="https://pkg.go.dev/github.com/anthropics/anthropic-sdk-go/v2">anthropic</a>.<a href="https://pkg.go.dev/github.com/anthropics/anthropic-sdk-go/v2#BetaTelemetryDestinationWorkspace">BetaTelemetryDestinationWorkspace</a>], <a href="https://pkg.go.dev/builtin#error">error</a>)</code>
- <code title="post /v1/organizations/telemetry_destinations/{destination_id}/workspaces/{workspace_id}">client.Beta.Organization.TelemetryDestinations.Workspaces.<a href="https://pkg.go.dev/github.com/anthropics/anthropic-sdk-go/v2#BetaOrganizationTelemetryDestinationWorkspaceService.Add">Add</a>(ctx <a href="https://pkg.go.dev/context">context</a>.<a href="https://pkg.go.dev/context#Context">Context</a>, workspaceID <a href="https://pkg.go.dev/builtin#string">string</a>, params <a href="https://pkg.go.dev/github.com/anthropics/anthropic-sdk-go/v2">anthropic</a>.<a href="https://pkg.go.dev/github.com/anthropics/anthropic-sdk-go/v2#BetaOrganizationTelemetryDestinationWorkspaceAddParams">BetaOrganizationTelemetryDestinationWorkspaceAddParams</a>) (\*<a href="https://pkg.go.dev/github.com/anthropics/anthropic-sdk-go/v2">anthropic</a>.<a href="https://pkg.go.dev/github.com/anthropics/anthropic-sdk-go/v2#BetaTelemetryDestinationWorkspace">BetaTelemetryDestinationWorkspace</a>, <a href="https://pkg.go.dev/builtin#error">error</a>)</code>
- <code title="delete /v1/organizations/telemetry_destinations/{destination_id}/workspaces/{workspace_id}">client.Beta.Organization.TelemetryDestinations.Workspaces.<a href="https://pkg.go.dev/github.com/anthropics/anthropic-sdk-go/v2#BetaOrganizationTelemetryDestinationWorkspaceService.Remove">Remove</a>(ctx <a href="https://pkg.go.dev/context">context</a>.<a href="https://pkg.go.dev/context#Context">Context</a>, workspaceID <a href="https://pkg.go.dev/builtin#string">string</a>, params <a href="https://pkg.go.dev/github.com/anthropics/anthropic-sdk-go/v2">anthropic</a>.<a href="https://pkg.go.dev/github.com/anthropics/anthropic-sdk-go/v2#BetaOrganizationTelemetryDestinationWorkspaceRemoveParams">BetaOrganizationTelemetryDestinationWorkspaceRemoveParams</a>) (\*<a href="https://pkg.go.dev/github.com/anthropics/anthropic-sdk-go/v2">anthropic</a>.<a href="https://pkg.go.dev/github.com/anthropics/anthropic-sdk-go/v2#BetaDeletedTelemetryDestinationWorkspace">BetaDeletedTelemetryDestinationWorkspace</a>, <a href="https://pkg.go.dev/builtin#error">error</a>)</code>

### Webhooks

Response Types:

- <a href="https://pkg.go.dev/github.com/anthropics/anthropic-sdk-go/v2">anthropic</a>.<a href="https://pkg.go.dev/github.com/anthropics/anthropic-sdk-go/v2#BetaDeletedOrganizationWebhookEndpoint">BetaDeletedOrganizationWebhookEndpoint</a>
- <a href="https://pkg.go.dev/github.com/anthropics/anthropic-sdk-go/v2">anthropic</a>.<a href="https://pkg.go.dev/github.com/anthropics/anthropic-sdk-go/v2#BetaNewOrganizationWebhookEndpoint">BetaNewOrganizationWebhookEndpoint</a>
- <a href="https://pkg.go.dev/github.com/anthropics/anthropic-sdk-go/v2">anthropic</a>.<a href="https://pkg.go.dev/github.com/anthropics/anthropic-sdk-go/v2#BetaOrganizationWebhookEndpoint">BetaOrganizationWebhookEndpoint</a>
- <a href="https://pkg.go.dev/github.com/anthropics/anthropic-sdk-go/v2">anthropic</a>.<a href="https://pkg.go.dev/github.com/anthropics/anthropic-sdk-go/v2#BetaOrganizationWebhookEndpointSigningSecret">BetaOrganizationWebhookEndpointSigningSecret</a>
- <a href="https://pkg.go.dev/github.com/anthropics/anthropic-sdk-go/v2">anthropic</a>.<a href="https://pkg.go.dev/github.com/anthropics/anthropic-sdk-go/v2#BetaOrganizationWebhookEndpointState">BetaOrganizationWebhookEndpointState</a>

Methods:

- <code title="post /v1/organizations/webhooks">client.Beta.Organization.Webhooks.<a href="https://pkg.go.dev/github.com/anthropics/anthropic-sdk-go/v2#BetaOrganizationWebhookService.New">New</a>(ctx <a href="https://pkg.go.dev/context">context</a>.<a href="https://pkg.go.dev/context#Context">Context</a>, params <a href="https://pkg.go.dev/github.com/anthropics/anthropic-sdk-go/v2">anthropic</a>.<a href="https://pkg.go.dev/github.com/anthropics/anthropic-sdk-go/v2#BetaOrganizationWebhookNewParams">BetaOrganizationWebhookNewParams</a>) (\*<a href="https://pkg.go.dev/github.com/anthropics/anthropic-sdk-go/v2">anthropic</a>.<a href="https://pkg.go.dev/github.com/anthropics/anthropic-sdk-go/v2#BetaNewOrganizationWebhookEndpoint">BetaNewOrganizationWebhookEndpoint</a>, <a href="https://pkg.go.dev/builtin#error">error</a>)</code>
- <code title="get /v1/organizations/webhooks/{webhook_endpoint_id}">client.Beta.Organization.Webhooks.<a href="https://pkg.go.dev/github.com/anthropics/anthropic-sdk-go/v2#BetaOrganizationWebhookService.Get">Get</a>(ctx <a href="https://pkg.go.dev/context">context</a>.<a href="https://pkg.go.dev/context#Context">Context</a>, webhookEndpointID <a href="https://pkg.go.dev/builtin#string">string</a>, query <a href="https://pkg.go.dev/github.com/anthropics/anthropic-sdk-go/v2">anthropic</a>.<a href="https://pkg.go.dev/github.com/anthropics/anthropic-sdk-go/v2#BetaOrganizationWebhookGetParams">BetaOrganizationWebhookGetParams</a>) (\*<a href="https://pkg.go.dev/github.com/anthropics/anthropic-sdk-go/v2">anthropic</a>.<a href="https://pkg.go.dev/github.com/anthropics/anthropic-sdk-go/v2#BetaOrganizationWebhookEndpoint">BetaOrganizationWebhookEndpoint</a>, <a href="https://pkg.go.dev/builtin#error">error</a>)</code>
- <code title="post /v1/organizations/webhooks/{webhook_endpoint_id}">client.Beta.Organization.Webhooks.<a href="https://pkg.go.dev/github.com/anthropics/anthropic-sdk-go/v2#BetaOrganizationWebhookService.Update">Update</a>(ctx <a href="https://pkg.go.dev/context">context</a>.<a href="https://pkg.go.dev/context#Context">Context</a>, webhookEndpointID <a href="https://pkg.go.dev/builtin#string">string</a>, params <a href="https://pkg.go.dev/github.com/anthropics/anthropic-sdk-go/v2">anthropic</a>.<a href="https://pkg.go.dev/github.com/anthropics/anthropic-sdk-go/v2#BetaOrganizationWebhookUpdateParams">BetaOrganizationWebhookUpdateParams</a>) (\*<a href="https://pkg.go.dev/github.com/anthropics/anthropic-sdk-go/v2">anthropic</a>.<a href="https://pkg.go.dev/github.com/anthropics/anthropic-sdk-go/v2#BetaOrganizationWebhookEndpoint">BetaOrganizationWebhookEndpoint</a>, <a href="https://pkg.go.dev/builtin#error">error</a>)</code>
- <code title="get /v1/organizations/webhooks">client.Beta.Organization.Webhooks.<a href="https://pkg.go.dev/github.com/anthropics/anthropic-sdk-go/v2#BetaOrganizationWebhookService.List">List</a>(ctx <a href="https://pkg.go.dev/context">context</a>.<a href="https://pkg.go.dev/context#Context">Context</a>, params <a href="https://pkg.go.dev/github.com/anthropics/anthropic-sdk-go/v2">anthropic</a>.<a href="https://pkg.go.dev/github.com/anthropics/anthropic-sdk-go/v2#BetaOrganizationWebhookListParams">BetaOrganizationWebhookListParams</a>) (\*<a href="https://pkg.go.dev/github.com/anthropics/anthropic-sdk-go/v2/packages/pagination">pagination</a>.<a href="https://pkg.go.dev/github.com/anthropics/anthropic-sdk-go/v2/packages/pagination#Page">Page</a>[<a href="https://pkg.go.dev/github.com/anthropics/anthropic-sdk-go/v2">anthropic</a>.<a href="https://pkg.go.dev/github.com/anthropics/anthropic-sdk-go/v2#BetaOrganizationWebhookEndpoint">BetaOrganizationWebhookEndpoint</a>], <a href="https://pkg.go.dev/builtin#error">error</a>)</code>
- <code title="delete /v1/organizations/webhooks/{webhook_endpoint_id}">client.Beta.Organization.Webhooks.<a href="https://pkg.go.dev/github.com/anthropics/anthropic-sdk-go/v2#BetaOrganizationWebhookService.Delete">Delete</a>(ctx <a href="https://pkg.go.dev/context">context</a>.<a href="https://pkg.go.dev/context#Context">Context</a>, webhookEndpointID <a href="https://pkg.go.dev/builtin#string">string</a>, body <a href="https://pkg.go.dev/github.com/anthropics/anthropic-sdk-go/v2">anthropic</a>.<a href="https://pkg.go.dev/github.com/anthropics/anthropic-sdk-go/v2#BetaOrganizationWebhookDeleteParams">BetaOrganizationWebhookDeleteParams</a>) (\*<a href="https://pkg.go.dev/github.com/anthropics/anthropic-sdk-go/v2">anthropic</a>.<a href="https://pkg.go.dev/github.com/anthropics/anthropic-sdk-go/v2#BetaDeletedOrganizationWebhookEndpoint">BetaDeletedOrganizationWebhookEndpoint</a>, <a href="https://pkg.go.dev/builtin#error">error</a>)</code>
- <code title="post /v1/organizations/webhooks/{webhook_endpoint_id}/regenerate_signing_secret">client.Beta.Organization.Webhooks.<a href="https://pkg.go.dev/github.com/anthropics/anthropic-sdk-go/v2#BetaOrganizationWebhookService.RegenerateSigningSecret">RegenerateSigningSecret</a>(ctx <a href="https://pkg.go.dev/context">context</a>.<a href="https://pkg.go.dev/context#Context">Context</a>, webhookEndpointID <a href="https://pkg.go.dev/builtin#string">string</a>, body <a href="https://pkg.go.dev/github.com/anthropics/anthropic-sdk-go/v2">anthropic</a>.<a href="https://pkg.go.dev/github.com/anthropics/anthropic-sdk-go/v2#BetaOrganizationWebhookRegenerateSigningSecretParams">BetaOrganizationWebhookRegenerateSigningSecretParams</a>) (\*<a href="https://pkg.go.dev/github.com/anthropics/anthropic-sdk-go/v2">anthropic</a>.<a href="https://pkg.go.dev/github.com/anthropics/anthropic-sdk-go/v2#BetaOrganizationWebhookEndpointSigningSecret">BetaOrganizationWebhookEndpointSigningSecret</a>, <a href="https://pkg.go.dev/builtin#error">error</a>)</code>

### Apps

#### ProjectTagKeys

Response Types:

- <a href="https://pkg.go.dev/github.com/anthropics/anthropic-sdk-go/v2">anthropic</a>.<a href="https://pkg.go.dev/github.com/anthropics/anthropic-sdk-go/v2#BetaProjectTagKey">BetaProjectTagKey</a>
- <a href="https://pkg.go.dev/github.com/anthropics/anthropic-sdk-go/v2">anthropic</a>.<a href="https://pkg.go.dev/github.com/anthropics/anthropic-sdk-go/v2#BetaTagKeyArchivedErrorDetails">BetaTagKeyArchivedErrorDetails</a>
- <a href="https://pkg.go.dev/github.com/anthropics/anthropic-sdk-go/v2">anthropic</a>.<a href="https://pkg.go.dev/github.com/anthropics/anthropic-sdk-go/v2#BetaTagKeyNotListErrorDetails">BetaTagKeyNotListErrorDetails</a>
- <a href="https://pkg.go.dev/github.com/anthropics/anthropic-sdk-go/v2">anthropic</a>.<a href="https://pkg.go.dev/github.com/anthropics/anthropic-sdk-go/v2#BetaTagValueArchivedErrorDetails">BetaTagValueArchivedErrorDetails</a>
- <a href="https://pkg.go.dev/github.com/anthropics/anthropic-sdk-go/v2">anthropic</a>.<a href="https://pkg.go.dev/github.com/anthropics/anthropic-sdk-go/v2#BetaTagValueNotOnListErrorDetails">BetaTagValueNotOnListErrorDetails</a>
- <a href="https://pkg.go.dev/github.com/anthropics/anthropic-sdk-go/v2">anthropic</a>.<a href="https://pkg.go.dev/github.com/anthropics/anthropic-sdk-go/v2#BetaTooManyListedTagValuesErrorDetails">BetaTooManyListedTagValuesErrorDetails</a>
- <a href="https://pkg.go.dev/github.com/anthropics/anthropic-sdk-go/v2">anthropic</a>.<a href="https://pkg.go.dev/github.com/anthropics/anthropic-sdk-go/v2#BetaTooManyUnlistedTagValuesErrorDetails">BetaTooManyUnlistedTagValuesErrorDetails</a>
- <a href="https://pkg.go.dev/github.com/anthropics/anthropic-sdk-go/v2">anthropic</a>.<a href="https://pkg.go.dev/github.com/anthropics/anthropic-sdk-go/v2#BetaUnknownTagKeyErrorDetails">BetaUnknownTagKeyErrorDetails</a>

Methods:

- <code title="get /v1/organizations/apps/project_tag_keys/{project_tag_key_id}">client.Beta.Organization.Apps.ProjectTagKeys.<a href="https://pkg.go.dev/github.com/anthropics/anthropic-sdk-go/v2#BetaOrganizationAppProjectTagKeyService.Get">Get</a>(ctx <a href="https://pkg.go.dev/context">context</a>.<a href="https://pkg.go.dev/context#Context">Context</a>, projectTagKeyID <a href="https://pkg.go.dev/builtin#string">string</a>, query <a href="https://pkg.go.dev/github.com/anthropics/anthropic-sdk-go/v2">anthropic</a>.<a href="https://pkg.go.dev/github.com/anthropics/anthropic-sdk-go/v2#BetaOrganizationAppProjectTagKeyGetParams">BetaOrganizationAppProjectTagKeyGetParams</a>) (\*<a href="https://pkg.go.dev/github.com/anthropics/anthropic-sdk-go/v2">anthropic</a>.<a href="https://pkg.go.dev/github.com/anthropics/anthropic-sdk-go/v2#BetaProjectTagKey">BetaProjectTagKey</a>, <a href="https://pkg.go.dev/builtin#error">error</a>)</code>
- <code title="get /v1/organizations/apps/project_tag_keys">client.Beta.Organization.Apps.ProjectTagKeys.<a href="https://pkg.go.dev/github.com/anthropics/anthropic-sdk-go/v2#BetaOrganizationAppProjectTagKeyService.List">List</a>(ctx <a href="https://pkg.go.dev/context">context</a>.<a href="https://pkg.go.dev/context#Context">Context</a>, params <a href="https://pkg.go.dev/github.com/anthropics/anthropic-sdk-go/v2">anthropic</a>.<a href="https://pkg.go.dev/github.com/anthropics/anthropic-sdk-go/v2#BetaOrganizationAppProjectTagKeyListParams">BetaOrganizationAppProjectTagKeyListParams</a>) (\*<a href="https://pkg.go.dev/github.com/anthropics/anthropic-sdk-go/v2/packages/pagination">pagination</a>.<a href="https://pkg.go.dev/github.com/anthropics/anthropic-sdk-go/v2/packages/pagination#PageCursor">PageCursor</a>[<a href="https://pkg.go.dev/github.com/anthropics/anthropic-sdk-go/v2">anthropic</a>.<a href="https://pkg.go.dev/github.com/anthropics/anthropic-sdk-go/v2#BetaProjectTagKey">BetaProjectTagKey</a>], <a href="https://pkg.go.dev/builtin#error">error</a>)</code>

##### Values

Response Types:

- <a href="https://pkg.go.dev/github.com/anthropics/anthropic-sdk-go/v2">anthropic</a>.<a href="https://pkg.go.dev/github.com/anthropics/anthropic-sdk-go/v2#BetaProjectTagValue">BetaProjectTagValue</a>

Methods:

- <code title="post /v1/organizations/apps/project_tag_keys/{project_tag_key_id}/values">client.Beta.Organization.Apps.ProjectTagKeys.Values.<a href="https://pkg.go.dev/github.com/anthropics/anthropic-sdk-go/v2#BetaOrganizationAppProjectTagKeyValueService.New">New</a>(ctx <a href="https://pkg.go.dev/context">context</a>.<a href="https://pkg.go.dev/context#Context">Context</a>, projectTagKeyID <a href="https://pkg.go.dev/builtin#string">string</a>, params <a href="https://pkg.go.dev/github.com/anthropics/anthropic-sdk-go/v2">anthropic</a>.<a href="https://pkg.go.dev/github.com/anthropics/anthropic-sdk-go/v2#BetaOrganizationAppProjectTagKeyValueNewParams">BetaOrganizationAppProjectTagKeyValueNewParams</a>) (\*<a href="https://pkg.go.dev/github.com/anthropics/anthropic-sdk-go/v2">anthropic</a>.<a href="https://pkg.go.dev/github.com/anthropics/anthropic-sdk-go/v2#BetaProjectTagValue">BetaProjectTagValue</a>, <a href="https://pkg.go.dev/builtin#error">error</a>)</code>
- <code title="get /v1/organizations/apps/project_tag_keys/{project_tag_key_id}/values">client.Beta.Organization.Apps.ProjectTagKeys.Values.<a href="https://pkg.go.dev/github.com/anthropics/anthropic-sdk-go/v2#BetaOrganizationAppProjectTagKeyValueService.List">List</a>(ctx <a href="https://pkg.go.dev/context">context</a>.<a href="https://pkg.go.dev/context#Context">Context</a>, projectTagKeyID <a href="https://pkg.go.dev/builtin#string">string</a>, params <a href="https://pkg.go.dev/github.com/anthropics/anthropic-sdk-go/v2">anthropic</a>.<a href="https://pkg.go.dev/github.com/anthropics/anthropic-sdk-go/v2#BetaOrganizationAppProjectTagKeyValueListParams">BetaOrganizationAppProjectTagKeyValueListParams</a>) (\*<a href="https://pkg.go.dev/github.com/anthropics/anthropic-sdk-go/v2/packages/pagination">pagination</a>.<a href="https://pkg.go.dev/github.com/anthropics/anthropic-sdk-go/v2/packages/pagination#PageCursor">PageCursor</a>[<a href="https://pkg.go.dev/github.com/anthropics/anthropic-sdk-go/v2">anthropic</a>.<a href="https://pkg.go.dev/github.com/anthropics/anthropic-sdk-go/v2#BetaProjectTagValue">BetaProjectTagValue</a>], <a href="https://pkg.go.dev/builtin#error">error</a>)</code>

#### Projects

##### Tags

Response Types:

- <a href="https://pkg.go.dev/github.com/anthropics/anthropic-sdk-go/v2">anthropic</a>.<a href="https://pkg.go.dev/github.com/anthropics/anthropic-sdk-go/v2#BetaProjectTags">BetaProjectTags</a>

Methods:

- <code title="get /v1/organizations/apps/projects/{claude_project_id}/tags">client.Beta.Organization.Apps.Projects.Tags.<a href="https://pkg.go.dev/github.com/anthropics/anthropic-sdk-go/v2#BetaOrganizationAppProjectTagService.Get">Get</a>(ctx <a href="https://pkg.go.dev/context">context</a>.<a href="https://pkg.go.dev/context#Context">Context</a>, claudeProjectID <a href="https://pkg.go.dev/builtin#string">string</a>, query <a href="https://pkg.go.dev/github.com/anthropics/anthropic-sdk-go/v2">anthropic</a>.<a href="https://pkg.go.dev/github.com/anthropics/anthropic-sdk-go/v2#BetaOrganizationAppProjectTagGetParams">BetaOrganizationAppProjectTagGetParams</a>) (\*<a href="https://pkg.go.dev/github.com/anthropics/anthropic-sdk-go/v2">anthropic</a>.<a href="https://pkg.go.dev/github.com/anthropics/anthropic-sdk-go/v2#BetaProjectTags">BetaProjectTags</a>, <a href="https://pkg.go.dev/builtin#error">error</a>)</code>
- <code title="post /v1/organizations/apps/projects/{claude_project_id}/tags">client.Beta.Organization.Apps.Projects.Tags.<a href="https://pkg.go.dev/github.com/anthropics/anthropic-sdk-go/v2#BetaOrganizationAppProjectTagService.Update">Update</a>(ctx <a href="https://pkg.go.dev/context">context</a>.<a href="https://pkg.go.dev/context#Context">Context</a>, claudeProjectID <a href="https://pkg.go.dev/builtin#string">string</a>, params <a href="https://pkg.go.dev/github.com/anthropics/anthropic-sdk-go/v2">anthropic</a>.<a href="https://pkg.go.dev/github.com/anthropics/anthropic-sdk-go/v2#BetaOrganizationAppProjectTagUpdateParams">BetaOrganizationAppProjectTagUpdateParams</a>) (\*<a href="https://pkg.go.dev/github.com/anthropics/anthropic-sdk-go/v2">anthropic</a>.<a href="https://pkg.go.dev/github.com/anthropics/anthropic-sdk-go/v2#BetaProjectTags">BetaProjectTags</a>, <a href="https://pkg.go.dev/builtin#error">error</a>)</code>

### ClaudeCode

#### ManagedSettings

Response Types:

- <a href="https://pkg.go.dev/github.com/anthropics/anthropic-sdk-go/v2">anthropic</a>.<a href="https://pkg.go.dev/github.com/anthropics/anthropic-sdk-go/v2#BetaCMEKFeatureUnsupportedErrorDetails">BetaCMEKFeatureUnsupportedErrorDetails</a>
- <a href="https://pkg.go.dev/github.com/anthropics/anthropic-sdk-go/v2">anthropic</a>.<a href="https://pkg.go.dev/github.com/anthropics/anthropic-sdk-go/v2#BetaRBACGroupManagedSettingsNotFoundErrorDetails">BetaRBACGroupManagedSettingsNotFoundErrorDetails</a>
- <a href="https://pkg.go.dev/github.com/anthropics/anthropic-sdk-go/v2">anthropic</a>.<a href="https://pkg.go.dev/github.com/anthropics/anthropic-sdk-go/v2#BetaRBACGroupOrderLimitExceededErrorDetails">BetaRBACGroupOrderLimitExceededErrorDetails</a>
- <a href="https://pkg.go.dev/github.com/anthropics/anthropic-sdk-go/v2">anthropic</a>.<a href="https://pkg.go.dev/github.com/anthropics/anthropic-sdk-go/v2#BetaSettingsDocumentLimitExceededErrorDetails">BetaSettingsDocumentLimitExceededErrorDetails</a>
- <a href="https://pkg.go.dev/github.com/anthropics/anthropic-sdk-go/v2">anthropic</a>.<a href="https://pkg.go.dev/github.com/anthropics/anthropic-sdk-go/v2#BetaSettingsHistoryLimitExceededErrorDetails">BetaSettingsHistoryLimitExceededErrorDetails</a>

##### Configuration

Params Types:

- <a href="https://pkg.go.dev/github.com/anthropics/anthropic-sdk-go/v2">anthropic</a>.<a href="https://pkg.go.dev/github.com/anthropics/anthropic-sdk-go/v2#BetaClaudeCodeManagedSettingsModeParamUnion">BetaClaudeCodeManagedSettingsModeParamUnion</a>
- <a href="https://pkg.go.dev/github.com/anthropics/anthropic-sdk-go/v2">anthropic</a>.<a href="https://pkg.go.dev/github.com/anthropics/anthropic-sdk-go/v2#BetaClaudeCodeManagedSettingsOrganizationModeParam">BetaClaudeCodeManagedSettingsOrganizationModeParam</a>
- <a href="https://pkg.go.dev/github.com/anthropics/anthropic-sdk-go/v2">anthropic</a>.<a href="https://pkg.go.dev/github.com/anthropics/anthropic-sdk-go/v2#BetaClaudeCodeManagedSettingsRBACGroupsModeParam">BetaClaudeCodeManagedSettingsRBACGroupsModeParam</a>

Response Types:

- <a href="https://pkg.go.dev/github.com/anthropics/anthropic-sdk-go/v2">anthropic</a>.<a href="https://pkg.go.dev/github.com/anthropics/anthropic-sdk-go/v2#BetaClaudeCodeManagedSettingsConfiguration">BetaClaudeCodeManagedSettingsConfiguration</a>
- <a href="https://pkg.go.dev/github.com/anthropics/anthropic-sdk-go/v2">anthropic</a>.<a href="https://pkg.go.dev/github.com/anthropics/anthropic-sdk-go/v2#BetaClaudeCodeManagedSettingsModeUnion">BetaClaudeCodeManagedSettingsModeUnion</a>
- <a href="https://pkg.go.dev/github.com/anthropics/anthropic-sdk-go/v2">anthropic</a>.<a href="https://pkg.go.dev/github.com/anthropics/anthropic-sdk-go/v2#BetaClaudeCodeManagedSettingsOrganizationMode">BetaClaudeCodeManagedSettingsOrganizationMode</a>
- <a href="https://pkg.go.dev/github.com/anthropics/anthropic-sdk-go/v2">anthropic</a>.<a href="https://pkg.go.dev/github.com/anthropics/anthropic-sdk-go/v2#BetaClaudeCodeManagedSettingsRBACGroupsMode">BetaClaudeCodeManagedSettingsRBACGroupsMode</a>

Methods:

- <code title="get /v1/organizations/claude_code/managed_settings/configuration">client.Beta.Organization.ClaudeCode.ManagedSettings.Configuration.<a href="https://pkg.go.dev/github.com/anthropics/anthropic-sdk-go/v2#BetaOrganizationClaudeCodeManagedSettingConfigurationService.Get">Get</a>(ctx <a href="https://pkg.go.dev/context">context</a>.<a href="https://pkg.go.dev/context#Context">Context</a>, query <a href="https://pkg.go.dev/github.com/anthropics/anthropic-sdk-go/v2">anthropic</a>.<a href="https://pkg.go.dev/github.com/anthropics/anthropic-sdk-go/v2#BetaOrganizationClaudeCodeManagedSettingConfigurationGetParams">BetaOrganizationClaudeCodeManagedSettingConfigurationGetParams</a>) (\*<a href="https://pkg.go.dev/github.com/anthropics/anthropic-sdk-go/v2">anthropic</a>.<a href="https://pkg.go.dev/github.com/anthropics/anthropic-sdk-go/v2#BetaClaudeCodeManagedSettingsConfiguration">BetaClaudeCodeManagedSettingsConfiguration</a>, <a href="https://pkg.go.dev/builtin#error">error</a>)</code>
- <code title="post /v1/organizations/claude_code/managed_settings/configuration">client.Beta.Organization.ClaudeCode.ManagedSettings.Configuration.<a href="https://pkg.go.dev/github.com/anthropics/anthropic-sdk-go/v2#BetaOrganizationClaudeCodeManagedSettingConfigurationService.Update">Update</a>(ctx <a href="https://pkg.go.dev/context">context</a>.<a href="https://pkg.go.dev/context#Context">Context</a>, params <a href="https://pkg.go.dev/github.com/anthropics/anthropic-sdk-go/v2">anthropic</a>.<a href="https://pkg.go.dev/github.com/anthropics/anthropic-sdk-go/v2#BetaOrganizationClaudeCodeManagedSettingConfigurationUpdateParams">BetaOrganizationClaudeCodeManagedSettingConfigurationUpdateParams</a>) (\*<a href="https://pkg.go.dev/github.com/anthropics/anthropic-sdk-go/v2">anthropic</a>.<a href="https://pkg.go.dev/github.com/anthropics/anthropic-sdk-go/v2#BetaClaudeCodeManagedSettingsConfiguration">BetaClaudeCodeManagedSettingsConfiguration</a>, <a href="https://pkg.go.dev/builtin#error">error</a>)</code>

##### RBACGroups

Response Types:

- <a href="https://pkg.go.dev/github.com/anthropics/anthropic-sdk-go/v2">anthropic</a>.<a href="https://pkg.go.dev/github.com/anthropics/anthropic-sdk-go/v2#BetaClaudeCodeRBACGroupManagedSettings">BetaClaudeCodeRBACGroupManagedSettings</a>
- <a href="https://pkg.go.dev/github.com/anthropics/anthropic-sdk-go/v2">anthropic</a>.<a href="https://pkg.go.dev/github.com/anthropics/anthropic-sdk-go/v2#BetaClaudeCodeRBACGroupManagedSettingsSummary">BetaClaudeCodeRBACGroupManagedSettingsSummary</a>
- <a href="https://pkg.go.dev/github.com/anthropics/anthropic-sdk-go/v2">anthropic</a>.<a href="https://pkg.go.dev/github.com/anthropics/anthropic-sdk-go/v2#BetaClaudeCodeRBACGroupStatusUnion">BetaClaudeCodeRBACGroupStatusUnion</a>
- <a href="https://pkg.go.dev/github.com/anthropics/anthropic-sdk-go/v2">anthropic</a>.<a href="https://pkg.go.dev/github.com/anthropics/anthropic-sdk-go/v2#BetaClaudeCodeRBACGroupStatusActive">BetaClaudeCodeRBACGroupStatusActive</a>
- <a href="https://pkg.go.dev/github.com/anthropics/anthropic-sdk-go/v2">anthropic</a>.<a href="https://pkg.go.dev/github.com/anthropics/anthropic-sdk-go/v2#BetaClaudeCodeRBACGroupStatusDeleted">BetaClaudeCodeRBACGroupStatusDeleted</a>
- <a href="https://pkg.go.dev/github.com/anthropics/anthropic-sdk-go/v2">anthropic</a>.<a href="https://pkg.go.dev/github.com/anthropics/anthropic-sdk-go/v2#BetaClaudeCodeRBACGroupStatusUnknown">BetaClaudeCodeRBACGroupStatusUnknown</a>
- <a href="https://pkg.go.dev/github.com/anthropics/anthropic-sdk-go/v2">anthropic</a>.<a href="https://pkg.go.dev/github.com/anthropics/anthropic-sdk-go/v2#BetaDeletedClaudeCodeRBACGroupManagedSettings">BetaDeletedClaudeCodeRBACGroupManagedSettings</a>

Methods:

- <code title="get /v1/organizations/claude_code/managed_settings/rbac_groups/{rbac_group_id}">client.Beta.Organization.ClaudeCode.ManagedSettings.RBACGroups.<a href="https://pkg.go.dev/github.com/anthropics/anthropic-sdk-go/v2#BetaOrganizationClaudeCodeManagedSettingRBACGroupService.Get">Get</a>(ctx <a href="https://pkg.go.dev/context">context</a>.<a href="https://pkg.go.dev/context#Context">Context</a>, rbacGroupID <a href="https://pkg.go.dev/builtin#string">string</a>, query <a href="https://pkg.go.dev/github.com/anthropics/anthropic-sdk-go/v2">anthropic</a>.<a href="https://pkg.go.dev/github.com/anthropics/anthropic-sdk-go/v2#BetaOrganizationClaudeCodeManagedSettingRBACGroupGetParams">BetaOrganizationClaudeCodeManagedSettingRBACGroupGetParams</a>) (\*<a href="https://pkg.go.dev/github.com/anthropics/anthropic-sdk-go/v2">anthropic</a>.<a href="https://pkg.go.dev/github.com/anthropics/anthropic-sdk-go/v2#BetaClaudeCodeRBACGroupManagedSettings">BetaClaudeCodeRBACGroupManagedSettings</a>, <a href="https://pkg.go.dev/builtin#error">error</a>)</code>
- <code title="get /v1/organizations/claude_code/managed_settings/rbac_groups">client.Beta.Organization.ClaudeCode.ManagedSettings.RBACGroups.<a href="https://pkg.go.dev/github.com/anthropics/anthropic-sdk-go/v2#BetaOrganizationClaudeCodeManagedSettingRBACGroupService.List">List</a>(ctx <a href="https://pkg.go.dev/context">context</a>.<a href="https://pkg.go.dev/context#Context">Context</a>, params <a href="https://pkg.go.dev/github.com/anthropics/anthropic-sdk-go/v2">anthropic</a>.<a href="https://pkg.go.dev/github.com/anthropics/anthropic-sdk-go/v2#BetaOrganizationClaudeCodeManagedSettingRBACGroupListParams">BetaOrganizationClaudeCodeManagedSettingRBACGroupListParams</a>) (\*<a href="https://pkg.go.dev/github.com/anthropics/anthropic-sdk-go/v2/packages/pagination">pagination</a>.<a href="https://pkg.go.dev/github.com/anthropics/anthropic-sdk-go/v2/packages/pagination#PageCursor">PageCursor</a>[<a href="https://pkg.go.dev/github.com/anthropics/anthropic-sdk-go/v2">anthropic</a>.<a href="https://pkg.go.dev/github.com/anthropics/anthropic-sdk-go/v2#BetaClaudeCodeRBACGroupManagedSettingsSummary">BetaClaudeCodeRBACGroupManagedSettingsSummary</a>], <a href="https://pkg.go.dev/builtin#error">error</a>)</code>
- <code title="delete /v1/organizations/claude_code/managed_settings/rbac_groups/{rbac_group_id}">client.Beta.Organization.ClaudeCode.ManagedSettings.RBACGroups.<a href="https://pkg.go.dev/github.com/anthropics/anthropic-sdk-go/v2#BetaOrganizationClaudeCodeManagedSettingRBACGroupService.Delete">Delete</a>(ctx <a href="https://pkg.go.dev/context">context</a>.<a href="https://pkg.go.dev/context#Context">Context</a>, rbacGroupID <a href="https://pkg.go.dev/builtin#string">string</a>, body <a href="https://pkg.go.dev/github.com/anthropics/anthropic-sdk-go/v2">anthropic</a>.<a href="https://pkg.go.dev/github.com/anthropics/anthropic-sdk-go/v2#BetaOrganizationClaudeCodeManagedSettingRBACGroupDeleteParams">BetaOrganizationClaudeCodeManagedSettingRBACGroupDeleteParams</a>) (\*<a href="https://pkg.go.dev/github.com/anthropics/anthropic-sdk-go/v2">anthropic</a>.<a href="https://pkg.go.dev/github.com/anthropics/anthropic-sdk-go/v2#BetaDeletedClaudeCodeRBACGroupManagedSettings">BetaDeletedClaudeCodeRBACGroupManagedSettings</a>, <a href="https://pkg.go.dev/builtin#error">error</a>)</code>
- <code title="post /v1/organizations/claude_code/managed_settings/rbac_groups/{rbac_group_id}">client.Beta.Organization.ClaudeCode.ManagedSettings.RBACGroups.<a href="https://pkg.go.dev/github.com/anthropics/anthropic-sdk-go/v2#BetaOrganizationClaudeCodeManagedSettingRBACGroupService.Set">Set</a>(ctx <a href="https://pkg.go.dev/context">context</a>.<a href="https://pkg.go.dev/context#Context">Context</a>, rbacGroupID <a href="https://pkg.go.dev/builtin#string">string</a>, params <a href="https://pkg.go.dev/github.com/anthropics/anthropic-sdk-go/v2">anthropic</a>.<a href="https://pkg.go.dev/github.com/anthropics/anthropic-sdk-go/v2#BetaOrganizationClaudeCodeManagedSettingRBACGroupSetParams">BetaOrganizationClaudeCodeManagedSettingRBACGroupSetParams</a>) (\*<a href="https://pkg.go.dev/github.com/anthropics/anthropic-sdk-go/v2">anthropic</a>.<a href="https://pkg.go.dev/github.com/anthropics/anthropic-sdk-go/v2#BetaClaudeCodeRBACGroupManagedSettings">BetaClaudeCodeRBACGroupManagedSettings</a>, <a href="https://pkg.go.dev/builtin#error">error</a>)</code>

##### RBACGroupDefault

Response Types:

- <a href="https://pkg.go.dev/github.com/anthropics/anthropic-sdk-go/v2">anthropic</a>.<a href="https://pkg.go.dev/github.com/anthropics/anthropic-sdk-go/v2#BetaClaudeCodeRBACGroupDefaultManagedSettings">BetaClaudeCodeRBACGroupDefaultManagedSettings</a>

Methods:

- <code title="get /v1/organizations/claude_code/managed_settings/rbac_group_default">client.Beta.Organization.ClaudeCode.ManagedSettings.RBACGroupDefault.<a href="https://pkg.go.dev/github.com/anthropics/anthropic-sdk-go/v2#BetaOrganizationClaudeCodeManagedSettingRBACGroupDefaultService.Get">Get</a>(ctx <a href="https://pkg.go.dev/context">context</a>.<a href="https://pkg.go.dev/context#Context">Context</a>, query <a href="https://pkg.go.dev/github.com/anthropics/anthropic-sdk-go/v2">anthropic</a>.<a href="https://pkg.go.dev/github.com/anthropics/anthropic-sdk-go/v2#BetaOrganizationClaudeCodeManagedSettingRBACGroupDefaultGetParams">BetaOrganizationClaudeCodeManagedSettingRBACGroupDefaultGetParams</a>) (\*<a href="https://pkg.go.dev/github.com/anthropics/anthropic-sdk-go/v2">anthropic</a>.<a href="https://pkg.go.dev/github.com/anthropics/anthropic-sdk-go/v2#BetaClaudeCodeRBACGroupDefaultManagedSettings">BetaClaudeCodeRBACGroupDefaultManagedSettings</a>, <a href="https://pkg.go.dev/builtin#error">error</a>)</code>
- <code title="post /v1/organizations/claude_code/managed_settings/rbac_group_default">client.Beta.Organization.ClaudeCode.ManagedSettings.RBACGroupDefault.<a href="https://pkg.go.dev/github.com/anthropics/anthropic-sdk-go/v2#BetaOrganizationClaudeCodeManagedSettingRBACGroupDefaultService.Update">Update</a>(ctx <a href="https://pkg.go.dev/context">context</a>.<a href="https://pkg.go.dev/context#Context">Context</a>, params <a href="https://pkg.go.dev/github.com/anthropics/anthropic-sdk-go/v2">anthropic</a>.<a href="https://pkg.go.dev/github.com/anthropics/anthropic-sdk-go/v2#BetaOrganizationClaudeCodeManagedSettingRBACGroupDefaultUpdateParams">BetaOrganizationClaudeCodeManagedSettingRBACGroupDefaultUpdateParams</a>) (\*<a href="https://pkg.go.dev/github.com/anthropics/anthropic-sdk-go/v2">anthropic</a>.<a href="https://pkg.go.dev/github.com/anthropics/anthropic-sdk-go/v2#BetaClaudeCodeRBACGroupDefaultManagedSettings">BetaClaudeCodeRBACGroupDefaultManagedSettings</a>, <a href="https://pkg.go.dev/builtin#error">error</a>)</code>

### ClaudeTag

Params Types:

- <a href="https://pkg.go.dev/github.com/anthropics/anthropic-sdk-go/v2">anthropic</a>.<a href="https://pkg.go.dev/github.com/anthropics/anthropic-sdk-go/v2#BetaClaudeTagGuestPolicyUnionParam">BetaClaudeTagGuestPolicyUnionParam</a>
- <a href="https://pkg.go.dev/github.com/anthropics/anthropic-sdk-go/v2">anthropic</a>.<a href="https://pkg.go.dev/github.com/anthropics/anthropic-sdk-go/v2#BetaClaudeTagGuestPolicyAllowParam">BetaClaudeTagGuestPolicyAllowParam</a>
- <a href="https://pkg.go.dev/github.com/anthropics/anthropic-sdk-go/v2">anthropic</a>.<a href="https://pkg.go.dev/github.com/anthropics/anthropic-sdk-go/v2#BetaClaudeTagGuestPolicyChannelOnlyParam">BetaClaudeTagGuestPolicyChannelOnlyParam</a>
- <a href="https://pkg.go.dev/github.com/anthropics/anthropic-sdk-go/v2">anthropic</a>.<a href="https://pkg.go.dev/github.com/anthropics/anthropic-sdk-go/v2#BetaClaudeTagGuestPolicyRestrictParam">BetaClaudeTagGuestPolicyRestrictParam</a>
- <a href="https://pkg.go.dev/github.com/anthropics/anthropic-sdk-go/v2">anthropic</a>.<a href="https://pkg.go.dev/github.com/anthropics/anthropic-sdk-go/v2#BetaClaudeTagReplyModeUnionParam">BetaClaudeTagReplyModeUnionParam</a>
- <a href="https://pkg.go.dev/github.com/anthropics/anthropic-sdk-go/v2">anthropic</a>.<a href="https://pkg.go.dev/github.com/anthropics/anthropic-sdk-go/v2#BetaClaudeTagReplyModeAlwaysAwakeParam">BetaClaudeTagReplyModeAlwaysAwakeParam</a>
- <a href="https://pkg.go.dev/github.com/anthropics/anthropic-sdk-go/v2">anthropic</a>.<a href="https://pkg.go.dev/github.com/anthropics/anthropic-sdk-go/v2#BetaClaudeTagReplyModeAutomaticParam">BetaClaudeTagReplyModeAutomaticParam</a>
- <a href="https://pkg.go.dev/github.com/anthropics/anthropic-sdk-go/v2">anthropic</a>.<a href="https://pkg.go.dev/github.com/anthropics/anthropic-sdk-go/v2#BetaClaudeTagReplyModeMentionOnlyParam">BetaClaudeTagReplyModeMentionOnlyParam</a>
- <a href="https://pkg.go.dev/github.com/anthropics/anthropic-sdk-go/v2">anthropic</a>.<a href="https://pkg.go.dev/github.com/anthropics/anthropic-sdk-go/v2#BetaClaudeTagReplyModeThreadParam">BetaClaudeTagReplyModeThreadParam</a>
- <a href="https://pkg.go.dev/github.com/anthropics/anthropic-sdk-go/v2">anthropic</a>.<a href="https://pkg.go.dev/github.com/anthropics/anthropic-sdk-go/v2#BetaClaudeTagSettingsCreateParam">BetaClaudeTagSettingsCreateParam</a>
- <a href="https://pkg.go.dev/github.com/anthropics/anthropic-sdk-go/v2">anthropic</a>.<a href="https://pkg.go.dev/github.com/anthropics/anthropic-sdk-go/v2#BetaClaudeTagSettingsUpdateParam">BetaClaudeTagSettingsUpdateParam</a>
- <a href="https://pkg.go.dev/github.com/anthropics/anthropic-sdk-go/v2">anthropic</a>.<a href="https://pkg.go.dev/github.com/anthropics/anthropic-sdk-go/v2#BetaClaudeTagSlackChannelIdentifiersParam">BetaClaudeTagSlackChannelIdentifiersParam</a>

Response Types:

- <a href="https://pkg.go.dev/github.com/anthropics/anthropic-sdk-go/v2">anthropic</a>.<a href="https://pkg.go.dev/github.com/anthropics/anthropic-sdk-go/v2#BetaAPIKeyScopeMissingErrorDetails">BetaAPIKeyScopeMissingErrorDetails</a>
- <a href="https://pkg.go.dev/github.com/anthropics/anthropic-sdk-go/v2">anthropic</a>.<a href="https://pkg.go.dev/github.com/anthropics/anthropic-sdk-go/v2#BetaBundleAttachmentNotSupportedErrorDetails">BetaBundleAttachmentNotSupportedErrorDetails</a>
- <a href="https://pkg.go.dev/github.com/anthropics/anthropic-sdk-go/v2">anthropic</a>.<a href="https://pkg.go.dev/github.com/anthropics/anthropic-sdk-go/v2#BetaBundleLimitExceededErrorDetails">BetaBundleLimitExceededErrorDetails</a>
- <a href="https://pkg.go.dev/github.com/anthropics/anthropic-sdk-go/v2">anthropic</a>.<a href="https://pkg.go.dev/github.com/anthropics/anthropic-sdk-go/v2#BetaBundleOnCallErrorDetails">BetaBundleOnCallErrorDetails</a>
- <a href="https://pkg.go.dev/github.com/anthropics/anthropic-sdk-go/v2">anthropic</a>.<a href="https://pkg.go.dev/github.com/anthropics/anthropic-sdk-go/v2#BetaClaudeTagCredentialsNotEnabledErrorDetails">BetaClaudeTagCredentialsNotEnabledErrorDetails</a>
- <a href="https://pkg.go.dev/github.com/anthropics/anthropic-sdk-go/v2">anthropic</a>.<a href="https://pkg.go.dev/github.com/anthropics/anthropic-sdk-go/v2#BetaClaudeTagDefaultSettingSource">BetaClaudeTagDefaultSettingSource</a>
- <a href="https://pkg.go.dev/github.com/anthropics/anthropic-sdk-go/v2">anthropic</a>.<a href="https://pkg.go.dev/github.com/anthropics/anthropic-sdk-go/v2#BetaClaudeTagGuestPolicyUnion">BetaClaudeTagGuestPolicyUnion</a>
- <a href="https://pkg.go.dev/github.com/anthropics/anthropic-sdk-go/v2">anthropic</a>.<a href="https://pkg.go.dev/github.com/anthropics/anthropic-sdk-go/v2#BetaClaudeTagGuestPolicyAllow">BetaClaudeTagGuestPolicyAllow</a>
- <a href="https://pkg.go.dev/github.com/anthropics/anthropic-sdk-go/v2">anthropic</a>.<a href="https://pkg.go.dev/github.com/anthropics/anthropic-sdk-go/v2#BetaClaudeTagGuestPolicyChannelOnly">BetaClaudeTagGuestPolicyChannelOnly</a>
- <a href="https://pkg.go.dev/github.com/anthropics/anthropic-sdk-go/v2">anthropic</a>.<a href="https://pkg.go.dev/github.com/anthropics/anthropic-sdk-go/v2#BetaClaudeTagGuestPolicyRestrict">BetaClaudeTagGuestPolicyRestrict</a>
- <a href="https://pkg.go.dev/github.com/anthropics/anthropic-sdk-go/v2">anthropic</a>.<a href="https://pkg.go.dev/github.com/anthropics/anthropic-sdk-go/v2#BetaClaudeTagReplyModeUnion">BetaClaudeTagReplyModeUnion</a>
- <a href="https://pkg.go.dev/github.com/anthropics/anthropic-sdk-go/v2">anthropic</a>.<a href="https://pkg.go.dev/github.com/anthropics/anthropic-sdk-go/v2#BetaClaudeTagReplyModeAlwaysAwake">BetaClaudeTagReplyModeAlwaysAwake</a>
- <a href="https://pkg.go.dev/github.com/anthropics/anthropic-sdk-go/v2">anthropic</a>.<a href="https://pkg.go.dev/github.com/anthropics/anthropic-sdk-go/v2#BetaClaudeTagReplyModeAutomatic">BetaClaudeTagReplyModeAutomatic</a>
- <a href="https://pkg.go.dev/github.com/anthropics/anthropic-sdk-go/v2">anthropic</a>.<a href="https://pkg.go.dev/github.com/anthropics/anthropic-sdk-go/v2#BetaClaudeTagReplyModeMentionOnly">BetaClaudeTagReplyModeMentionOnly</a>
- <a href="https://pkg.go.dev/github.com/anthropics/anthropic-sdk-go/v2">anthropic</a>.<a href="https://pkg.go.dev/github.com/anthropics/anthropic-sdk-go/v2#BetaClaudeTagReplyModeThread">BetaClaudeTagReplyModeThread</a>
- <a href="https://pkg.go.dev/github.com/anthropics/anthropic-sdk-go/v2">anthropic</a>.<a href="https://pkg.go.dev/github.com/anthropics/anthropic-sdk-go/v2#BetaClaudeTagSettingSourceUnion">BetaClaudeTagSettingSourceUnion</a>
- <a href="https://pkg.go.dev/github.com/anthropics/anthropic-sdk-go/v2">anthropic</a>.<a href="https://pkg.go.dev/github.com/anthropics/anthropic-sdk-go/v2#BetaClaudeTagSettingSources">BetaClaudeTagSettingSources</a>
- <a href="https://pkg.go.dev/github.com/anthropics/anthropic-sdk-go/v2">anthropic</a>.<a href="https://pkg.go.dev/github.com/anthropics/anthropic-sdk-go/v2#BetaClaudeTagSettings">BetaClaudeTagSettings</a>
- <a href="https://pkg.go.dev/github.com/anthropics/anthropic-sdk-go/v2">anthropic</a>.<a href="https://pkg.go.dev/github.com/anthropics/anthropic-sdk-go/v2#BetaClaudeTagSlackChannelIdentifiers">BetaClaudeTagSlackChannelIdentifiers</a>
- <a href="https://pkg.go.dev/github.com/anthropics/anthropic-sdk-go/v2">anthropic</a>.<a href="https://pkg.go.dev/github.com/anthropics/anthropic-sdk-go/v2#BetaClaudeTagSlackChannelSettingSource">BetaClaudeTagSlackChannelSettingSource</a>
- <a href="https://pkg.go.dev/github.com/anthropics/anthropic-sdk-go/v2">anthropic</a>.<a href="https://pkg.go.dev/github.com/anthropics/anthropic-sdk-go/v2#BetaClaudeTagSlackDefaultSettingSource">BetaClaudeTagSlackDefaultSettingSource</a>
- <a href="https://pkg.go.dev/github.com/anthropics/anthropic-sdk-go/v2">anthropic</a>.<a href="https://pkg.go.dev/github.com/anthropics/anthropic-sdk-go/v2#BetaClaudeTagSlackGridChannelSettingSource">BetaClaudeTagSlackGridChannelSettingSource</a>
- <a href="https://pkg.go.dev/github.com/anthropics/anthropic-sdk-go/v2">anthropic</a>.<a href="https://pkg.go.dev/github.com/anthropics/anthropic-sdk-go/v2#BetaClaudeTagSlackParentChannelSettingSource">BetaClaudeTagSlackParentChannelSettingSource</a>
- <a href="https://pkg.go.dev/github.com/anthropics/anthropic-sdk-go/v2">anthropic</a>.<a href="https://pkg.go.dev/github.com/anthropics/anthropic-sdk-go/v2#BetaClaudeTagSlackWorkspaceIdentifiers">BetaClaudeTagSlackWorkspaceIdentifiers</a>
- <a href="https://pkg.go.dev/github.com/anthropics/anthropic-sdk-go/v2">anthropic</a>.<a href="https://pkg.go.dev/github.com/anthropics/anthropic-sdk-go/v2#BetaClaudeTagSlackWorkspaceSettingSource">BetaClaudeTagSlackWorkspaceSettingSource</a>
- <a href="https://pkg.go.dev/github.com/anthropics/anthropic-sdk-go/v2">anthropic</a>.<a href="https://pkg.go.dev/github.com/anthropics/anthropic-sdk-go/v2#BetaClaudeTagWritesNotEnabledErrorDetails">BetaClaudeTagWritesNotEnabledErrorDetails</a>
- <a href="https://pkg.go.dev/github.com/anthropics/anthropic-sdk-go/v2">anthropic</a>.<a href="https://pkg.go.dev/github.com/anthropics/anthropic-sdk-go/v2#BetaComplianceConfigurationRestrictedErrorDetails">BetaComplianceConfigurationRestrictedErrorDetails</a>
- <a href="https://pkg.go.dev/github.com/anthropics/anthropic-sdk-go/v2">anthropic</a>.<a href="https://pkg.go.dev/github.com/anthropics/anthropic-sdk-go/v2#BetaDomainAlreadyExistsErrorDetails">BetaDomainAlreadyExistsErrorDetails</a>
- <a href="https://pkg.go.dev/github.com/anthropics/anthropic-sdk-go/v2">anthropic</a>.<a href="https://pkg.go.dev/github.com/anthropics/anthropic-sdk-go/v2#BetaDomainLimitExceededErrorDetails">BetaDomainLimitExceededErrorDetails</a>
- <a href="https://pkg.go.dev/github.com/anthropics/anthropic-sdk-go/v2">anthropic</a>.<a href="https://pkg.go.dev/github.com/anthropics/anthropic-sdk-go/v2#BetaDomainReadOnlyErrorDetails">BetaDomainReadOnlyErrorDetails</a>
- <a href="https://pkg.go.dev/github.com/anthropics/anthropic-sdk-go/v2">anthropic</a>.<a href="https://pkg.go.dev/github.com/anthropics/anthropic-sdk-go/v2#BetaOrganizationLevelScopedAPIKeyRequiredErrorDetails">BetaOrganizationLevelScopedAPIKeyRequiredErrorDetails</a>
- <a href="https://pkg.go.dev/github.com/anthropics/anthropic-sdk-go/v2">anthropic</a>.<a href="https://pkg.go.dev/github.com/anthropics/anthropic-sdk-go/v2#BetaPluginLimitExceededErrorDetails">BetaPluginLimitExceededErrorDetails</a>
- <a href="https://pkg.go.dev/github.com/anthropics/anthropic-sdk-go/v2">anthropic</a>.<a href="https://pkg.go.dev/github.com/anthropics/anthropic-sdk-go/v2#BetaPluginNotAvailableErrorDetails">BetaPluginNotAvailableErrorDetails</a>
- <a href="https://pkg.go.dev/github.com/anthropics/anthropic-sdk-go/v2">anthropic</a>.<a href="https://pkg.go.dev/github.com/anthropics/anthropic-sdk-go/v2#BetaRepositoryLimitExceededErrorDetails">BetaRepositoryLimitExceededErrorDetails</a>
- <a href="https://pkg.go.dev/github.com/anthropics/anthropic-sdk-go/v2">anthropic</a>.<a href="https://pkg.go.dev/github.com/anthropics/anthropic-sdk-go/v2#BetaRepositoryNotAvailableErrorDetails">BetaRepositoryNotAvailableErrorDetails</a>
- <a href="https://pkg.go.dev/github.com/anthropics/anthropic-sdk-go/v2">anthropic</a>.<a href="https://pkg.go.dev/github.com/anthropics/anthropic-sdk-go/v2#BetaRepositoryReadOnlyErrorDetails">BetaRepositoryReadOnlyErrorDetails</a>
- <a href="https://pkg.go.dev/github.com/anthropics/anthropic-sdk-go/v2">anthropic</a>.<a href="https://pkg.go.dev/github.com/anthropics/anthropic-sdk-go/v2#BetaRepositoryRenamedErrorDetails">BetaRepositoryRenamedErrorDetails</a>
- <a href="https://pkg.go.dev/github.com/anthropics/anthropic-sdk-go/v2">anthropic</a>.<a href="https://pkg.go.dev/github.com/anthropics/anthropic-sdk-go/v2#BetaRepositoryWritableErrorDetails">BetaRepositoryWritableErrorDetails</a>
- <a href="https://pkg.go.dev/github.com/anthropics/anthropic-sdk-go/v2">anthropic</a>.<a href="https://pkg.go.dev/github.com/anthropics/anthropic-sdk-go/v2#BetaSlackChannelSetUpEnvironmentNotFoundErrorDetails">BetaSlackChannelSetUpEnvironmentNotFoundErrorDetails</a>
- <a href="https://pkg.go.dev/github.com/anthropics/anthropic-sdk-go/v2">anthropic</a>.<a href="https://pkg.go.dev/github.com/anthropics/anthropic-sdk-go/v2#BetaSlackChannelSetUpSettingsConflictErrorDetails">BetaSlackChannelSetUpSettingsConflictErrorDetails</a>
- <a href="https://pkg.go.dev/github.com/anthropics/anthropic-sdk-go/v2">anthropic</a>.<a href="https://pkg.go.dev/github.com/anthropics/anthropic-sdk-go/v2#BetaSlackChannelSetUpSettingsRefusedErrorDetails">BetaSlackChannelSetUpSettingsRefusedErrorDetails</a>

#### SlackChannels

Response Types:

- <a href="https://pkg.go.dev/github.com/anthropics/anthropic-sdk-go/v2">anthropic</a>.<a href="https://pkg.go.dev/github.com/anthropics/anthropic-sdk-go/v2#BetaClaudeTagDeletedSlackChannel">BetaClaudeTagDeletedSlackChannel</a>
- <a href="https://pkg.go.dev/github.com/anthropics/anthropic-sdk-go/v2">anthropic</a>.<a href="https://pkg.go.dev/github.com/anthropics/anthropic-sdk-go/v2#BetaClaudeTagSlackChannel">BetaClaudeTagSlackChannel</a>

Methods:

- <code title="post /v1/organizations/claude_tag/slack_channels">client.Beta.Organization.ClaudeTag.SlackChannels.<a href="https://pkg.go.dev/github.com/anthropics/anthropic-sdk-go/v2#BetaOrganizationClaudeTagSlackChannelService.New">New</a>(ctx <a href="https://pkg.go.dev/context">context</a>.<a href="https://pkg.go.dev/context#Context">Context</a>, params <a href="https://pkg.go.dev/github.com/anthropics/anthropic-sdk-go/v2">anthropic</a>.<a href="https://pkg.go.dev/github.com/anthropics/anthropic-sdk-go/v2#BetaOrganizationClaudeTagSlackChannelNewParams">BetaOrganizationClaudeTagSlackChannelNewParams</a>) (\*<a href="https://pkg.go.dev/github.com/anthropics/anthropic-sdk-go/v2">anthropic</a>.<a href="https://pkg.go.dev/github.com/anthropics/anthropic-sdk-go/v2#BetaClaudeTagSlackChannel">BetaClaudeTagSlackChannel</a>, <a href="https://pkg.go.dev/builtin#error">error</a>)</code>
- <code title="get /v1/organizations/claude_tag/slack_channels/{id}">client.Beta.Organization.ClaudeTag.SlackChannels.<a href="https://pkg.go.dev/github.com/anthropics/anthropic-sdk-go/v2#BetaOrganizationClaudeTagSlackChannelService.Get">Get</a>(ctx <a href="https://pkg.go.dev/context">context</a>.<a href="https://pkg.go.dev/context#Context">Context</a>, id <a href="https://pkg.go.dev/builtin#string">string</a>, params <a href="https://pkg.go.dev/github.com/anthropics/anthropic-sdk-go/v2">anthropic</a>.<a href="https://pkg.go.dev/github.com/anthropics/anthropic-sdk-go/v2#BetaOrganizationClaudeTagSlackChannelGetParams">BetaOrganizationClaudeTagSlackChannelGetParams</a>) (\*<a href="https://pkg.go.dev/github.com/anthropics/anthropic-sdk-go/v2">anthropic</a>.<a href="https://pkg.go.dev/github.com/anthropics/anthropic-sdk-go/v2#BetaClaudeTagSlackChannel">BetaClaudeTagSlackChannel</a>, <a href="https://pkg.go.dev/builtin#error">error</a>)</code>
- <code title="post /v1/organizations/claude_tag/slack_channels/{id}">client.Beta.Organization.ClaudeTag.SlackChannels.<a href="https://pkg.go.dev/github.com/anthropics/anthropic-sdk-go/v2#BetaOrganizationClaudeTagSlackChannelService.Update">Update</a>(ctx <a href="https://pkg.go.dev/context">context</a>.<a href="https://pkg.go.dev/context#Context">Context</a>, id <a href="https://pkg.go.dev/builtin#string">string</a>, params <a href="https://pkg.go.dev/github.com/anthropics/anthropic-sdk-go/v2">anthropic</a>.<a href="https://pkg.go.dev/github.com/anthropics/anthropic-sdk-go/v2#BetaOrganizationClaudeTagSlackChannelUpdateParams">BetaOrganizationClaudeTagSlackChannelUpdateParams</a>) (\*<a href="https://pkg.go.dev/github.com/anthropics/anthropic-sdk-go/v2">anthropic</a>.<a href="https://pkg.go.dev/github.com/anthropics/anthropic-sdk-go/v2#BetaClaudeTagSlackChannel">BetaClaudeTagSlackChannel</a>, <a href="https://pkg.go.dev/builtin#error">error</a>)</code>
- <code title="get /v1/organizations/claude_tag/slack_channels">client.Beta.Organization.ClaudeTag.SlackChannels.<a href="https://pkg.go.dev/github.com/anthropics/anthropic-sdk-go/v2#BetaOrganizationClaudeTagSlackChannelService.List">List</a>(ctx <a href="https://pkg.go.dev/context">context</a>.<a href="https://pkg.go.dev/context#Context">Context</a>, params <a href="https://pkg.go.dev/github.com/anthropics/anthropic-sdk-go/v2">anthropic</a>.<a href="https://pkg.go.dev/github.com/anthropics/anthropic-sdk-go/v2#BetaOrganizationClaudeTagSlackChannelListParams">BetaOrganizationClaudeTagSlackChannelListParams</a>) (\*<a href="https://pkg.go.dev/github.com/anthropics/anthropic-sdk-go/v2/packages/pagination">pagination</a>.<a href="https://pkg.go.dev/github.com/anthropics/anthropic-sdk-go/v2/packages/pagination#PageCursor">PageCursor</a>[<a href="https://pkg.go.dev/github.com/anthropics/anthropic-sdk-go/v2">anthropic</a>.<a href="https://pkg.go.dev/github.com/anthropics/anthropic-sdk-go/v2#BetaClaudeTagSlackChannel">BetaClaudeTagSlackChannel</a>], <a href="https://pkg.go.dev/builtin#error">error</a>)</code>
- <code title="delete /v1/organizations/claude_tag/slack_channels/{id}">client.Beta.Organization.ClaudeTag.SlackChannels.<a href="https://pkg.go.dev/github.com/anthropics/anthropic-sdk-go/v2#BetaOrganizationClaudeTagSlackChannelService.Delete">Delete</a>(ctx <a href="https://pkg.go.dev/context">context</a>.<a href="https://pkg.go.dev/context#Context">Context</a>, id <a href="https://pkg.go.dev/builtin#string">string</a>, body <a href="https://pkg.go.dev/github.com/anthropics/anthropic-sdk-go/v2">anthropic</a>.<a href="https://pkg.go.dev/github.com/anthropics/anthropic-sdk-go/v2#BetaOrganizationClaudeTagSlackChannelDeleteParams">BetaOrganizationClaudeTagSlackChannelDeleteParams</a>) (\*<a href="https://pkg.go.dev/github.com/anthropics/anthropic-sdk-go/v2">anthropic</a>.<a href="https://pkg.go.dev/github.com/anthropics/anthropic-sdk-go/v2#BetaClaudeTagDeletedSlackChannel">BetaClaudeTagDeletedSlackChannel</a>, <a href="https://pkg.go.dev/builtin#error">error</a>)</code>

#### SlackWorkspaces

Response Types:

- <a href="https://pkg.go.dev/github.com/anthropics/anthropic-sdk-go/v2">anthropic</a>.<a href="https://pkg.go.dev/github.com/anthropics/anthropic-sdk-go/v2#BetaClaudeTagSlackWorkspace">BetaClaudeTagSlackWorkspace</a>

Methods:

- <code title="get /v1/organizations/claude_tag/slack_workspaces/{id}">client.Beta.Organization.ClaudeTag.SlackWorkspaces.<a href="https://pkg.go.dev/github.com/anthropics/anthropic-sdk-go/v2#BetaOrganizationClaudeTagSlackWorkspaceService.Get">Get</a>(ctx <a href="https://pkg.go.dev/context">context</a>.<a href="https://pkg.go.dev/context#Context">Context</a>, id <a href="https://pkg.go.dev/builtin#string">string</a>, params <a href="https://pkg.go.dev/github.com/anthropics/anthropic-sdk-go/v2">anthropic</a>.<a href="https://pkg.go.dev/github.com/anthropics/anthropic-sdk-go/v2#BetaOrganizationClaudeTagSlackWorkspaceGetParams">BetaOrganizationClaudeTagSlackWorkspaceGetParams</a>) (\*<a href="https://pkg.go.dev/github.com/anthropics/anthropic-sdk-go/v2">anthropic</a>.<a href="https://pkg.go.dev/github.com/anthropics/anthropic-sdk-go/v2#BetaClaudeTagSlackWorkspace">BetaClaudeTagSlackWorkspace</a>, <a href="https://pkg.go.dev/builtin#error">error</a>)</code>
- <code title="post /v1/organizations/claude_tag/slack_workspaces/{id}">client.Beta.Organization.ClaudeTag.SlackWorkspaces.<a href="https://pkg.go.dev/github.com/anthropics/anthropic-sdk-go/v2#BetaOrganizationClaudeTagSlackWorkspaceService.Update">Update</a>(ctx <a href="https://pkg.go.dev/context">context</a>.<a href="https://pkg.go.dev/context#Context">Context</a>, id <a href="https://pkg.go.dev/builtin#string">string</a>, params <a href="https://pkg.go.dev/github.com/anthropics/anthropic-sdk-go/v2">anthropic</a>.<a href="https://pkg.go.dev/github.com/anthropics/anthropic-sdk-go/v2#BetaOrganizationClaudeTagSlackWorkspaceUpdateParams">BetaOrganizationClaudeTagSlackWorkspaceUpdateParams</a>) (\*<a href="https://pkg.go.dev/github.com/anthropics/anthropic-sdk-go/v2">anthropic</a>.<a href="https://pkg.go.dev/github.com/anthropics/anthropic-sdk-go/v2#BetaClaudeTagSlackWorkspace">BetaClaudeTagSlackWorkspace</a>, <a href="https://pkg.go.dev/builtin#error">error</a>)</code>
- <code title="get /v1/organizations/claude_tag/slack_workspaces">client.Beta.Organization.ClaudeTag.SlackWorkspaces.<a href="https://pkg.go.dev/github.com/anthropics/anthropic-sdk-go/v2#BetaOrganizationClaudeTagSlackWorkspaceService.List">List</a>(ctx <a href="https://pkg.go.dev/context">context</a>.<a href="https://pkg.go.dev/context#Context">Context</a>, params <a href="https://pkg.go.dev/github.com/anthropics/anthropic-sdk-go/v2">anthropic</a>.<a href="https://pkg.go.dev/github.com/anthropics/anthropic-sdk-go/v2#BetaOrganizationClaudeTagSlackWorkspaceListParams">BetaOrganizationClaudeTagSlackWorkspaceListParams</a>) (\*<a href="https://pkg.go.dev/github.com/anthropics/anthropic-sdk-go/v2/packages/pagination">pagination</a>.<a href="https://pkg.go.dev/github.com/anthropics/anthropic-sdk-go/v2/packages/pagination#PageCursor">PageCursor</a>[<a href="https://pkg.go.dev/github.com/anthropics/anthropic-sdk-go/v2">anthropic</a>.<a href="https://pkg.go.dev/github.com/anthropics/anthropic-sdk-go/v2#BetaClaudeTagSlackWorkspace">BetaClaudeTagSlackWorkspace</a>], <a href="https://pkg.go.dev/builtin#error">error</a>)</code>

#### Bundles

Response Types:

- <a href="https://pkg.go.dev/github.com/anthropics/anthropic-sdk-go/v2">anthropic</a>.<a href="https://pkg.go.dev/github.com/anthropics/anthropic-sdk-go/v2#BetaClaudeTagBundle">BetaClaudeTagBundle</a>

Methods:

- <code title="post /v1/organizations/claude_tag/bundles">client.Beta.Organization.ClaudeTag.Bundles.<a href="https://pkg.go.dev/github.com/anthropics/anthropic-sdk-go/v2#BetaOrganizationClaudeTagBundleService.New">New</a>(ctx <a href="https://pkg.go.dev/context">context</a>.<a href="https://pkg.go.dev/context#Context">Context</a>, params <a href="https://pkg.go.dev/github.com/anthropics/anthropic-sdk-go/v2">anthropic</a>.<a href="https://pkg.go.dev/github.com/anthropics/anthropic-sdk-go/v2#BetaOrganizationClaudeTagBundleNewParams">BetaOrganizationClaudeTagBundleNewParams</a>) (\*<a href="https://pkg.go.dev/github.com/anthropics/anthropic-sdk-go/v2">anthropic</a>.<a href="https://pkg.go.dev/github.com/anthropics/anthropic-sdk-go/v2#BetaClaudeTagBundle">BetaClaudeTagBundle</a>, <a href="https://pkg.go.dev/builtin#error">error</a>)</code>
- <code title="get /v1/organizations/claude_tag/bundles/{bundle_id}">client.Beta.Organization.ClaudeTag.Bundles.<a href="https://pkg.go.dev/github.com/anthropics/anthropic-sdk-go/v2#BetaOrganizationClaudeTagBundleService.Get">Get</a>(ctx <a href="https://pkg.go.dev/context">context</a>.<a href="https://pkg.go.dev/context#Context">Context</a>, bundleID <a href="https://pkg.go.dev/builtin#string">string</a>, query <a href="https://pkg.go.dev/github.com/anthropics/anthropic-sdk-go/v2">anthropic</a>.<a href="https://pkg.go.dev/github.com/anthropics/anthropic-sdk-go/v2#BetaOrganizationClaudeTagBundleGetParams">BetaOrganizationClaudeTagBundleGetParams</a>) (\*<a href="https://pkg.go.dev/github.com/anthropics/anthropic-sdk-go/v2">anthropic</a>.<a href="https://pkg.go.dev/github.com/anthropics/anthropic-sdk-go/v2#BetaClaudeTagBundle">BetaClaudeTagBundle</a>, <a href="https://pkg.go.dev/builtin#error">error</a>)</code>
- <code title="post /v1/organizations/claude_tag/bundles/{bundle_id}">client.Beta.Organization.ClaudeTag.Bundles.<a href="https://pkg.go.dev/github.com/anthropics/anthropic-sdk-go/v2#BetaOrganizationClaudeTagBundleService.Update">Update</a>(ctx <a href="https://pkg.go.dev/context">context</a>.<a href="https://pkg.go.dev/context#Context">Context</a>, bundleID <a href="https://pkg.go.dev/builtin#string">string</a>, params <a href="https://pkg.go.dev/github.com/anthropics/anthropic-sdk-go/v2">anthropic</a>.<a href="https://pkg.go.dev/github.com/anthropics/anthropic-sdk-go/v2#BetaOrganizationClaudeTagBundleUpdateParams">BetaOrganizationClaudeTagBundleUpdateParams</a>) (\*<a href="https://pkg.go.dev/github.com/anthropics/anthropic-sdk-go/v2">anthropic</a>.<a href="https://pkg.go.dev/github.com/anthropics/anthropic-sdk-go/v2#BetaClaudeTagBundle">BetaClaudeTagBundle</a>, <a href="https://pkg.go.dev/builtin#error">error</a>)</code>
- <code title="get /v1/organizations/claude_tag/bundles">client.Beta.Organization.ClaudeTag.Bundles.<a href="https://pkg.go.dev/github.com/anthropics/anthropic-sdk-go/v2#BetaOrganizationClaudeTagBundleService.List">List</a>(ctx <a href="https://pkg.go.dev/context">context</a>.<a href="https://pkg.go.dev/context#Context">Context</a>, params <a href="https://pkg.go.dev/github.com/anthropics/anthropic-sdk-go/v2">anthropic</a>.<a href="https://pkg.go.dev/github.com/anthropics/anthropic-sdk-go/v2#BetaOrganizationClaudeTagBundleListParams">BetaOrganizationClaudeTagBundleListParams</a>) (\*<a href="https://pkg.go.dev/github.com/anthropics/anthropic-sdk-go/v2/packages/pagination">pagination</a>.<a href="https://pkg.go.dev/github.com/anthropics/anthropic-sdk-go/v2/packages/pagination#PageCursor">PageCursor</a>[<a href="https://pkg.go.dev/github.com/anthropics/anthropic-sdk-go/v2">anthropic</a>.<a href="https://pkg.go.dev/github.com/anthropics/anthropic-sdk-go/v2#BetaClaudeTagBundle">BetaClaudeTagBundle</a>], <a href="https://pkg.go.dev/builtin#error">error</a>)</code>

##### Plugins

Response Types:

- <a href="https://pkg.go.dev/github.com/anthropics/anthropic-sdk-go/v2">anthropic</a>.<a href="https://pkg.go.dev/github.com/anthropics/anthropic-sdk-go/v2#BetaClaudeTagBundlePlugins">BetaClaudeTagBundlePlugins</a>

Methods:

- <code title="get /v1/organizations/claude_tag/bundles/{bundle_id}/plugins">client.Beta.Organization.ClaudeTag.Bundles.Plugins.<a href="https://pkg.go.dev/github.com/anthropics/anthropic-sdk-go/v2#BetaOrganizationClaudeTagBundlePluginService.Get">Get</a>(ctx <a href="https://pkg.go.dev/context">context</a>.<a href="https://pkg.go.dev/context#Context">Context</a>, bundleID <a href="https://pkg.go.dev/builtin#string">string</a>, query <a href="https://pkg.go.dev/github.com/anthropics/anthropic-sdk-go/v2">anthropic</a>.<a href="https://pkg.go.dev/github.com/anthropics/anthropic-sdk-go/v2#BetaOrganizationClaudeTagBundlePluginGetParams">BetaOrganizationClaudeTagBundlePluginGetParams</a>) (\*<a href="https://pkg.go.dev/github.com/anthropics/anthropic-sdk-go/v2">anthropic</a>.<a href="https://pkg.go.dev/github.com/anthropics/anthropic-sdk-go/v2#BetaClaudeTagBundlePlugins">BetaClaudeTagBundlePlugins</a>, <a href="https://pkg.go.dev/builtin#error">error</a>)</code>
- <code title="post /v1/organizations/claude_tag/bundles/{bundle_id}/plugins">client.Beta.Organization.ClaudeTag.Bundles.Plugins.<a href="https://pkg.go.dev/github.com/anthropics/anthropic-sdk-go/v2#BetaOrganizationClaudeTagBundlePluginService.Update">Update</a>(ctx <a href="https://pkg.go.dev/context">context</a>.<a href="https://pkg.go.dev/context#Context">Context</a>, bundleID <a href="https://pkg.go.dev/builtin#string">string</a>, params <a href="https://pkg.go.dev/github.com/anthropics/anthropic-sdk-go/v2">anthropic</a>.<a href="https://pkg.go.dev/github.com/anthropics/anthropic-sdk-go/v2#BetaOrganizationClaudeTagBundlePluginUpdateParams">BetaOrganizationClaudeTagBundlePluginUpdateParams</a>) (\*<a href="https://pkg.go.dev/github.com/anthropics/anthropic-sdk-go/v2">anthropic</a>.<a href="https://pkg.go.dev/github.com/anthropics/anthropic-sdk-go/v2#BetaClaudeTagBundlePlugins">BetaClaudeTagBundlePlugins</a>, <a href="https://pkg.go.dev/builtin#error">error</a>)</code>

##### Repositories

Response Types:

- <a href="https://pkg.go.dev/github.com/anthropics/anthropic-sdk-go/v2">anthropic</a>.<a href="https://pkg.go.dev/github.com/anthropics/anthropic-sdk-go/v2#BetaClaudeTagBundleRepositories">BetaClaudeTagBundleRepositories</a>

Methods:

- <code title="get /v1/organizations/claude_tag/bundles/{bundle_id}/repositories">client.Beta.Organization.ClaudeTag.Bundles.Repositories.<a href="https://pkg.go.dev/github.com/anthropics/anthropic-sdk-go/v2#BetaOrganizationClaudeTagBundleRepositoryService.Get">Get</a>(ctx <a href="https://pkg.go.dev/context">context</a>.<a href="https://pkg.go.dev/context#Context">Context</a>, bundleID <a href="https://pkg.go.dev/builtin#string">string</a>, query <a href="https://pkg.go.dev/github.com/anthropics/anthropic-sdk-go/v2">anthropic</a>.<a href="https://pkg.go.dev/github.com/anthropics/anthropic-sdk-go/v2#BetaOrganizationClaudeTagBundleRepositoryGetParams">BetaOrganizationClaudeTagBundleRepositoryGetParams</a>) (\*<a href="https://pkg.go.dev/github.com/anthropics/anthropic-sdk-go/v2">anthropic</a>.<a href="https://pkg.go.dev/github.com/anthropics/anthropic-sdk-go/v2#BetaClaudeTagBundleRepositories">BetaClaudeTagBundleRepositories</a>, <a href="https://pkg.go.dev/builtin#error">error</a>)</code>
- <code title="post /v1/organizations/claude_tag/bundles/{bundle_id}/repositories">client.Beta.Organization.ClaudeTag.Bundles.Repositories.<a href="https://pkg.go.dev/github.com/anthropics/anthropic-sdk-go/v2#BetaOrganizationClaudeTagBundleRepositoryService.Update">Update</a>(ctx <a href="https://pkg.go.dev/context">context</a>.<a href="https://pkg.go.dev/context#Context">Context</a>, bundleID <a href="https://pkg.go.dev/builtin#string">string</a>, params <a href="https://pkg.go.dev/github.com/anthropics/anthropic-sdk-go/v2">anthropic</a>.<a href="https://pkg.go.dev/github.com/anthropics/anthropic-sdk-go/v2#BetaOrganizationClaudeTagBundleRepositoryUpdateParams">BetaOrganizationClaudeTagBundleRepositoryUpdateParams</a>) (\*<a href="https://pkg.go.dev/github.com/anthropics/anthropic-sdk-go/v2">anthropic</a>.<a href="https://pkg.go.dev/github.com/anthropics/anthropic-sdk-go/v2#BetaClaudeTagBundleRepositories">BetaClaudeTagBundleRepositories</a>, <a href="https://pkg.go.dev/builtin#error">error</a>)</code>

##### Credentials

Params Types:

- <a href="https://pkg.go.dev/github.com/anthropics/anthropic-sdk-go/v2">anthropic</a>.<a href="https://pkg.go.dev/github.com/anthropics/anthropic-sdk-go/v2#BetaClaudeTagBundleCredentialAuthParamUnion">BetaClaudeTagBundleCredentialAuthParamUnion</a>
- <a href="https://pkg.go.dev/github.com/anthropics/anthropic-sdk-go/v2">anthropic</a>.<a href="https://pkg.go.dev/github.com/anthropics/anthropic-sdk-go/v2#BetaClaudeTagBundleCredentialAuthUpdateUnionParam">BetaClaudeTagBundleCredentialAuthUpdateUnionParam</a>
- <a href="https://pkg.go.dev/github.com/anthropics/anthropic-sdk-go/v2">anthropic</a>.<a href="https://pkg.go.dev/github.com/anthropics/anthropic-sdk-go/v2#BetaClaudeTagBundleCredentialBasicAuthParam">BetaClaudeTagBundleCredentialBasicAuthParam</a>
- <a href="https://pkg.go.dev/github.com/anthropics/anthropic-sdk-go/v2">anthropic</a>.<a href="https://pkg.go.dev/github.com/anthropics/anthropic-sdk-go/v2#BetaClaudeTagBundleCredentialBearerAuthParam">BetaClaudeTagBundleCredentialBearerAuthParam</a>
- <a href="https://pkg.go.dev/github.com/anthropics/anthropic-sdk-go/v2">anthropic</a>.<a href="https://pkg.go.dev/github.com/anthropics/anthropic-sdk-go/v2#BetaClaudeTagBundleCredentialGCPServiceAccountKeyAuthParam">BetaClaudeTagBundleCredentialGCPServiceAccountKeyAuthParam</a>
- <a href="https://pkg.go.dev/github.com/anthropics/anthropic-sdk-go/v2">anthropic</a>.<a href="https://pkg.go.dev/github.com/anthropics/anthropic-sdk-go/v2#BetaClaudeTagBundleCredentialGCPServiceAccountKeyAuthUpdateParam">BetaClaudeTagBundleCredentialGCPServiceAccountKeyAuthUpdateParam</a>
- <a href="https://pkg.go.dev/github.com/anthropics/anthropic-sdk-go/v2">anthropic</a>.<a href="https://pkg.go.dev/github.com/anthropics/anthropic-sdk-go/v2#BetaClaudeTagBundleCredentialHeaderParam">BetaClaudeTagBundleCredentialHeaderParam</a>
- <a href="https://pkg.go.dev/github.com/anthropics/anthropic-sdk-go/v2">anthropic</a>.<a href="https://pkg.go.dev/github.com/anthropics/anthropic-sdk-go/v2#BetaClaudeTagBundleCredentialOAuth2JWTBearerAuthParam">BetaClaudeTagBundleCredentialOAuth2JWTBearerAuthParam</a>
- <a href="https://pkg.go.dev/github.com/anthropics/anthropic-sdk-go/v2">anthropic</a>.<a href="https://pkg.go.dev/github.com/anthropics/anthropic-sdk-go/v2#BetaClaudeTagBundleCredentialOAuth2JWTBearerAuthUpdateParam">BetaClaudeTagBundleCredentialOAuth2JWTBearerAuthUpdateParam</a>

Response Types:

- <a href="https://pkg.go.dev/github.com/anthropics/anthropic-sdk-go/v2">anthropic</a>.<a href="https://pkg.go.dev/github.com/anthropics/anthropic-sdk-go/v2#BetaClaudeTagBundleCredential">BetaClaudeTagBundleCredential</a>
- <a href="https://pkg.go.dev/github.com/anthropics/anthropic-sdk-go/v2">anthropic</a>.<a href="https://pkg.go.dev/github.com/anthropics/anthropic-sdk-go/v2#BetaClaudeTagBundleCredentialAnthropicOIDCAuth">BetaClaudeTagBundleCredentialAnthropicOIDCAuth</a>
- <a href="https://pkg.go.dev/github.com/anthropics/anthropic-sdk-go/v2">anthropic</a>.<a href="https://pkg.go.dev/github.com/anthropics/anthropic-sdk-go/v2#BetaClaudeTagBundleCredentialAuthUnion">BetaClaudeTagBundleCredentialAuthUnion</a>
- <a href="https://pkg.go.dev/github.com/anthropics/anthropic-sdk-go/v2">anthropic</a>.<a href="https://pkg.go.dev/github.com/anthropics/anthropic-sdk-go/v2#BetaClaudeTagBundleCredentialAWSSigV4Auth">BetaClaudeTagBundleCredentialAWSSigV4Auth</a>
- <a href="https://pkg.go.dev/github.com/anthropics/anthropic-sdk-go/v2">anthropic</a>.<a href="https://pkg.go.dev/github.com/anthropics/anthropic-sdk-go/v2#BetaClaudeTagBundleCredentialBasicAuth">BetaClaudeTagBundleCredentialBasicAuth</a>
- <a href="https://pkg.go.dev/github.com/anthropics/anthropic-sdk-go/v2">anthropic</a>.<a href="https://pkg.go.dev/github.com/anthropics/anthropic-sdk-go/v2#BetaClaudeTagBundleCredentialBearerAuth">BetaClaudeTagBundleCredentialBearerAuth</a>
- <a href="https://pkg.go.dev/github.com/anthropics/anthropic-sdk-go/v2">anthropic</a>.<a href="https://pkg.go.dev/github.com/anthropics/anthropic-sdk-go/v2#BetaClaudeTagBundleCredentialBodyParamAuthResp">BetaClaudeTagBundleCredentialBodyParamAuthResp</a>
- <a href="https://pkg.go.dev/github.com/anthropics/anthropic-sdk-go/v2">anthropic</a>.<a href="https://pkg.go.dev/github.com/anthropics/anthropic-sdk-go/v2#BetaClaudeTagBundleCredentialGCPIAPAuth">BetaClaudeTagBundleCredentialGCPIAPAuth</a>
- <a href="https://pkg.go.dev/github.com/anthropics/anthropic-sdk-go/v2">anthropic</a>.<a href="https://pkg.go.dev/github.com/anthropics/anthropic-sdk-go/v2#BetaClaudeTagBundleCredentialGCPServiceAccountKeyAuth">BetaClaudeTagBundleCredentialGCPServiceAccountKeyAuth</a>
- <a href="https://pkg.go.dev/github.com/anthropics/anthropic-sdk-go/v2">anthropic</a>.<a href="https://pkg.go.dev/github.com/anthropics/anthropic-sdk-go/v2#BetaClaudeTagBundleCredentialHeader">BetaClaudeTagBundleCredentialHeader</a>
- <a href="https://pkg.go.dev/github.com/anthropics/anthropic-sdk-go/v2">anthropic</a>.<a href="https://pkg.go.dev/github.com/anthropics/anthropic-sdk-go/v2#BetaClaudeTagBundleCredentialMCPOAuthAuth">BetaClaudeTagBundleCredentialMCPOAuthAuth</a>
- <a href="https://pkg.go.dev/github.com/anthropics/anthropic-sdk-go/v2">anthropic</a>.<a href="https://pkg.go.dev/github.com/anthropics/anthropic-sdk-go/v2#BetaClaudeTagBundleCredentialOAuth2AuthorizationCodeAuth">BetaClaudeTagBundleCredentialOAuth2AuthorizationCodeAuth</a>
- <a href="https://pkg.go.dev/github.com/anthropics/anthropic-sdk-go/v2">anthropic</a>.<a href="https://pkg.go.dev/github.com/anthropics/anthropic-sdk-go/v2#BetaClaudeTagBundleCredentialOAuth2ClientCredentialsAuth">BetaClaudeTagBundleCredentialOAuth2ClientCredentialsAuth</a>
- <a href="https://pkg.go.dev/github.com/anthropics/anthropic-sdk-go/v2">anthropic</a>.<a href="https://pkg.go.dev/github.com/anthropics/anthropic-sdk-go/v2#BetaClaudeTagBundleCredentialOAuth2JWTBearerAuth">BetaClaudeTagBundleCredentialOAuth2JWTBearerAuth</a>
- <a href="https://pkg.go.dev/github.com/anthropics/anthropic-sdk-go/v2">anthropic</a>.<a href="https://pkg.go.dev/github.com/anthropics/anthropic-sdk-go/v2#BetaClaudeTagDeletedBundleCredential">BetaClaudeTagDeletedBundleCredential</a>

Methods:

- <code title="post /v1/organizations/claude_tag/bundles/{bundle_id}/credentials">client.Beta.Organization.ClaudeTag.Bundles.Credentials.<a href="https://pkg.go.dev/github.com/anthropics/anthropic-sdk-go/v2#BetaOrganizationClaudeTagBundleCredentialService.New">New</a>(ctx <a href="https://pkg.go.dev/context">context</a>.<a href="https://pkg.go.dev/context#Context">Context</a>, bundleID <a href="https://pkg.go.dev/builtin#string">string</a>, params <a href="https://pkg.go.dev/github.com/anthropics/anthropic-sdk-go/v2">anthropic</a>.<a href="https://pkg.go.dev/github.com/anthropics/anthropic-sdk-go/v2#BetaOrganizationClaudeTagBundleCredentialNewParams">BetaOrganizationClaudeTagBundleCredentialNewParams</a>) (\*<a href="https://pkg.go.dev/github.com/anthropics/anthropic-sdk-go/v2">anthropic</a>.<a href="https://pkg.go.dev/github.com/anthropics/anthropic-sdk-go/v2#BetaClaudeTagBundleCredential">BetaClaudeTagBundleCredential</a>, <a href="https://pkg.go.dev/builtin#error">error</a>)</code>
- <code title="get /v1/organizations/claude_tag/bundles/{bundle_id}/credentials/{credential_id}">client.Beta.Organization.ClaudeTag.Bundles.Credentials.<a href="https://pkg.go.dev/github.com/anthropics/anthropic-sdk-go/v2#BetaOrganizationClaudeTagBundleCredentialService.Get">Get</a>(ctx <a href="https://pkg.go.dev/context">context</a>.<a href="https://pkg.go.dev/context#Context">Context</a>, credentialID <a href="https://pkg.go.dev/builtin#string">string</a>, params <a href="https://pkg.go.dev/github.com/anthropics/anthropic-sdk-go/v2">anthropic</a>.<a href="https://pkg.go.dev/github.com/anthropics/anthropic-sdk-go/v2#BetaOrganizationClaudeTagBundleCredentialGetParams">BetaOrganizationClaudeTagBundleCredentialGetParams</a>) (\*<a href="https://pkg.go.dev/github.com/anthropics/anthropic-sdk-go/v2">anthropic</a>.<a href="https://pkg.go.dev/github.com/anthropics/anthropic-sdk-go/v2#BetaClaudeTagBundleCredential">BetaClaudeTagBundleCredential</a>, <a href="https://pkg.go.dev/builtin#error">error</a>)</code>
- <code title="post /v1/organizations/claude_tag/bundles/{bundle_id}/credentials/{credential_id}">client.Beta.Organization.ClaudeTag.Bundles.Credentials.<a href="https://pkg.go.dev/github.com/anthropics/anthropic-sdk-go/v2#BetaOrganizationClaudeTagBundleCredentialService.Update">Update</a>(ctx <a href="https://pkg.go.dev/context">context</a>.<a href="https://pkg.go.dev/context#Context">Context</a>, credentialID <a href="https://pkg.go.dev/builtin#string">string</a>, params <a href="https://pkg.go.dev/github.com/anthropics/anthropic-sdk-go/v2">anthropic</a>.<a href="https://pkg.go.dev/github.com/anthropics/anthropic-sdk-go/v2#BetaOrganizationClaudeTagBundleCredentialUpdateParams">BetaOrganizationClaudeTagBundleCredentialUpdateParams</a>) (\*<a href="https://pkg.go.dev/github.com/anthropics/anthropic-sdk-go/v2">anthropic</a>.<a href="https://pkg.go.dev/github.com/anthropics/anthropic-sdk-go/v2#BetaClaudeTagBundleCredential">BetaClaudeTagBundleCredential</a>, <a href="https://pkg.go.dev/builtin#error">error</a>)</code>
- <code title="get /v1/organizations/claude_tag/bundles/{bundle_id}/credentials">client.Beta.Organization.ClaudeTag.Bundles.Credentials.<a href="https://pkg.go.dev/github.com/anthropics/anthropic-sdk-go/v2#BetaOrganizationClaudeTagBundleCredentialService.List">List</a>(ctx <a href="https://pkg.go.dev/context">context</a>.<a href="https://pkg.go.dev/context#Context">Context</a>, bundleID <a href="https://pkg.go.dev/builtin#string">string</a>, params <a href="https://pkg.go.dev/github.com/anthropics/anthropic-sdk-go/v2">anthropic</a>.<a href="https://pkg.go.dev/github.com/anthropics/anthropic-sdk-go/v2#BetaOrganizationClaudeTagBundleCredentialListParams">BetaOrganizationClaudeTagBundleCredentialListParams</a>) (\*<a href="https://pkg.go.dev/github.com/anthropics/anthropic-sdk-go/v2/packages/pagination">pagination</a>.<a href="https://pkg.go.dev/github.com/anthropics/anthropic-sdk-go/v2/packages/pagination#PageCursor">PageCursor</a>[<a href="https://pkg.go.dev/github.com/anthropics/anthropic-sdk-go/v2">anthropic</a>.<a href="https://pkg.go.dev/github.com/anthropics/anthropic-sdk-go/v2#BetaClaudeTagBundleCredential">BetaClaudeTagBundleCredential</a>], <a href="https://pkg.go.dev/builtin#error">error</a>)</code>
- <code title="delete /v1/organizations/claude_tag/bundles/{bundle_id}/credentials/{credential_id}">client.Beta.Organization.ClaudeTag.Bundles.Credentials.<a href="https://pkg.go.dev/github.com/anthropics/anthropic-sdk-go/v2#BetaOrganizationClaudeTagBundleCredentialService.Delete">Delete</a>(ctx <a href="https://pkg.go.dev/context">context</a>.<a href="https://pkg.go.dev/context#Context">Context</a>, credentialID <a href="https://pkg.go.dev/builtin#string">string</a>, params <a href="https://pkg.go.dev/github.com/anthropics/anthropic-sdk-go/v2">anthropic</a>.<a href="https://pkg.go.dev/github.com/anthropics/anthropic-sdk-go/v2#BetaOrganizationClaudeTagBundleCredentialDeleteParams">BetaOrganizationClaudeTagBundleCredentialDeleteParams</a>) (\*<a href="https://pkg.go.dev/github.com/anthropics/anthropic-sdk-go/v2">anthropic</a>.<a href="https://pkg.go.dev/github.com/anthropics/anthropic-sdk-go/v2#BetaClaudeTagDeletedBundleCredential">BetaClaudeTagDeletedBundleCredential</a>, <a href="https://pkg.go.dev/builtin#error">error</a>)</code>

##### Domains

Params Types:

- <a href="https://pkg.go.dev/github.com/anthropics/anthropic-sdk-go/v2">anthropic</a>.<a href="https://pkg.go.dev/github.com/anthropics/anthropic-sdk-go/v2#BetaClaudeTagBundleDomainActionUnionParam">BetaClaudeTagBundleDomainActionUnionParam</a>
- <a href="https://pkg.go.dev/github.com/anthropics/anthropic-sdk-go/v2">anthropic</a>.<a href="https://pkg.go.dev/github.com/anthropics/anthropic-sdk-go/v2#BetaClaudeTagBundleDomainAllowParam">BetaClaudeTagBundleDomainAllowParam</a>
- <a href="https://pkg.go.dev/github.com/anthropics/anthropic-sdk-go/v2">anthropic</a>.<a href="https://pkg.go.dev/github.com/anthropics/anthropic-sdk-go/v2#BetaClaudeTagBundleDomainBlockParam">BetaClaudeTagBundleDomainBlockParam</a>
- <a href="https://pkg.go.dev/github.com/anthropics/anthropic-sdk-go/v2">anthropic</a>.<a href="https://pkg.go.dev/github.com/anthropics/anthropic-sdk-go/v2#BetaClaudeTagBundleDomainMatchParam">BetaClaudeTagBundleDomainMatchParam</a>
- <a href="https://pkg.go.dev/github.com/anthropics/anthropic-sdk-go/v2">anthropic</a>.<a href="https://pkg.go.dev/github.com/anthropics/anthropic-sdk-go/v2#BetaClaudeTagBundleDomainMatchUpdateParam">BetaClaudeTagBundleDomainMatchUpdateParam</a>
- <a href="https://pkg.go.dev/github.com/anthropics/anthropic-sdk-go/v2">anthropic</a>.<a href="https://pkg.go.dev/github.com/anthropics/anthropic-sdk-go/v2#BetaClaudeTagBundleDomainMethod">BetaClaudeTagBundleDomainMethod</a>

Response Types:

- <a href="https://pkg.go.dev/github.com/anthropics/anthropic-sdk-go/v2">anthropic</a>.<a href="https://pkg.go.dev/github.com/anthropics/anthropic-sdk-go/v2#BetaClaudeTagBundleDomain">BetaClaudeTagBundleDomain</a>
- <a href="https://pkg.go.dev/github.com/anthropics/anthropic-sdk-go/v2">anthropic</a>.<a href="https://pkg.go.dev/github.com/anthropics/anthropic-sdk-go/v2#BetaClaudeTagBundleDomainActionUnion">BetaClaudeTagBundleDomainActionUnion</a>
- <a href="https://pkg.go.dev/github.com/anthropics/anthropic-sdk-go/v2">anthropic</a>.<a href="https://pkg.go.dev/github.com/anthropics/anthropic-sdk-go/v2#BetaClaudeTagBundleDomainAllow">BetaClaudeTagBundleDomainAllow</a>
- <a href="https://pkg.go.dev/github.com/anthropics/anthropic-sdk-go/v2">anthropic</a>.<a href="https://pkg.go.dev/github.com/anthropics/anthropic-sdk-go/v2#BetaClaudeTagBundleDomainBlock">BetaClaudeTagBundleDomainBlock</a>
- <a href="https://pkg.go.dev/github.com/anthropics/anthropic-sdk-go/v2">anthropic</a>.<a href="https://pkg.go.dev/github.com/anthropics/anthropic-sdk-go/v2#BetaClaudeTagBundleDomainMatch">BetaClaudeTagBundleDomainMatch</a>
- <a href="https://pkg.go.dev/github.com/anthropics/anthropic-sdk-go/v2">anthropic</a>.<a href="https://pkg.go.dev/github.com/anthropics/anthropic-sdk-go/v2#BetaClaudeTagBundleDomainMethod">BetaClaudeTagBundleDomainMethod</a>
- <a href="https://pkg.go.dev/github.com/anthropics/anthropic-sdk-go/v2">anthropic</a>.<a href="https://pkg.go.dev/github.com/anthropics/anthropic-sdk-go/v2#BetaClaudeTagDeletedBundleDomain">BetaClaudeTagDeletedBundleDomain</a>

Methods:

- <code title="post /v1/organizations/claude_tag/bundles/{bundle_id}/domains">client.Beta.Organization.ClaudeTag.Bundles.Domains.<a href="https://pkg.go.dev/github.com/anthropics/anthropic-sdk-go/v2#BetaOrganizationClaudeTagBundleDomainService.New">New</a>(ctx <a href="https://pkg.go.dev/context">context</a>.<a href="https://pkg.go.dev/context#Context">Context</a>, bundleID <a href="https://pkg.go.dev/builtin#string">string</a>, params <a href="https://pkg.go.dev/github.com/anthropics/anthropic-sdk-go/v2">anthropic</a>.<a href="https://pkg.go.dev/github.com/anthropics/anthropic-sdk-go/v2#BetaOrganizationClaudeTagBundleDomainNewParams">BetaOrganizationClaudeTagBundleDomainNewParams</a>) (\*<a href="https://pkg.go.dev/github.com/anthropics/anthropic-sdk-go/v2">anthropic</a>.<a href="https://pkg.go.dev/github.com/anthropics/anthropic-sdk-go/v2#BetaClaudeTagBundleDomain">BetaClaudeTagBundleDomain</a>, <a href="https://pkg.go.dev/builtin#error">error</a>)</code>
- <code title="get /v1/organizations/claude_tag/bundles/{bundle_id}/domains/{domain_id}">client.Beta.Organization.ClaudeTag.Bundles.Domains.<a href="https://pkg.go.dev/github.com/anthropics/anthropic-sdk-go/v2#BetaOrganizationClaudeTagBundleDomainService.Get">Get</a>(ctx <a href="https://pkg.go.dev/context">context</a>.<a href="https://pkg.go.dev/context#Context">Context</a>, domainID <a href="https://pkg.go.dev/builtin#string">string</a>, params <a href="https://pkg.go.dev/github.com/anthropics/anthropic-sdk-go/v2">anthropic</a>.<a href="https://pkg.go.dev/github.com/anthropics/anthropic-sdk-go/v2#BetaOrganizationClaudeTagBundleDomainGetParams">BetaOrganizationClaudeTagBundleDomainGetParams</a>) (\*<a href="https://pkg.go.dev/github.com/anthropics/anthropic-sdk-go/v2">anthropic</a>.<a href="https://pkg.go.dev/github.com/anthropics/anthropic-sdk-go/v2#BetaClaudeTagBundleDomain">BetaClaudeTagBundleDomain</a>, <a href="https://pkg.go.dev/builtin#error">error</a>)</code>
- <code title="post /v1/organizations/claude_tag/bundles/{bundle_id}/domains/{domain_id}">client.Beta.Organization.ClaudeTag.Bundles.Domains.<a href="https://pkg.go.dev/github.com/anthropics/anthropic-sdk-go/v2#BetaOrganizationClaudeTagBundleDomainService.Update">Update</a>(ctx <a href="https://pkg.go.dev/context">context</a>.<a href="https://pkg.go.dev/context#Context">Context</a>, domainID <a href="https://pkg.go.dev/builtin#string">string</a>, params <a href="https://pkg.go.dev/github.com/anthropics/anthropic-sdk-go/v2">anthropic</a>.<a href="https://pkg.go.dev/github.com/anthropics/anthropic-sdk-go/v2#BetaOrganizationClaudeTagBundleDomainUpdateParams">BetaOrganizationClaudeTagBundleDomainUpdateParams</a>) (\*<a href="https://pkg.go.dev/github.com/anthropics/anthropic-sdk-go/v2">anthropic</a>.<a href="https://pkg.go.dev/github.com/anthropics/anthropic-sdk-go/v2#BetaClaudeTagBundleDomain">BetaClaudeTagBundleDomain</a>, <a href="https://pkg.go.dev/builtin#error">error</a>)</code>
- <code title="get /v1/organizations/claude_tag/bundles/{bundle_id}/domains">client.Beta.Organization.ClaudeTag.Bundles.Domains.<a href="https://pkg.go.dev/github.com/anthropics/anthropic-sdk-go/v2#BetaOrganizationClaudeTagBundleDomainService.List">List</a>(ctx <a href="https://pkg.go.dev/context">context</a>.<a href="https://pkg.go.dev/context#Context">Context</a>, bundleID <a href="https://pkg.go.dev/builtin#string">string</a>, params <a href="https://pkg.go.dev/github.com/anthropics/anthropic-sdk-go/v2">anthropic</a>.<a href="https://pkg.go.dev/github.com/anthropics/anthropic-sdk-go/v2#BetaOrganizationClaudeTagBundleDomainListParams">BetaOrganizationClaudeTagBundleDomainListParams</a>) (\*<a href="https://pkg.go.dev/github.com/anthropics/anthropic-sdk-go/v2/packages/pagination">pagination</a>.<a href="https://pkg.go.dev/github.com/anthropics/anthropic-sdk-go/v2/packages/pagination#PageCursor">PageCursor</a>[<a href="https://pkg.go.dev/github.com/anthropics/anthropic-sdk-go/v2">anthropic</a>.<a href="https://pkg.go.dev/github.com/anthropics/anthropic-sdk-go/v2#BetaClaudeTagBundleDomain">BetaClaudeTagBundleDomain</a>], <a href="https://pkg.go.dev/builtin#error">error</a>)</code>
- <code title="delete /v1/organizations/claude_tag/bundles/{bundle_id}/domains/{domain_id}">client.Beta.Organization.ClaudeTag.Bundles.Domains.<a href="https://pkg.go.dev/github.com/anthropics/anthropic-sdk-go/v2#BetaOrganizationClaudeTagBundleDomainService.Delete">Delete</a>(ctx <a href="https://pkg.go.dev/context">context</a>.<a href="https://pkg.go.dev/context#Context">Context</a>, domainID <a href="https://pkg.go.dev/builtin#string">string</a>, params <a href="https://pkg.go.dev/github.com/anthropics/anthropic-sdk-go/v2">anthropic</a>.<a href="https://pkg.go.dev/github.com/anthropics/anthropic-sdk-go/v2#BetaOrganizationClaudeTagBundleDomainDeleteParams">BetaOrganizationClaudeTagBundleDomainDeleteParams</a>) (\*<a href="https://pkg.go.dev/github.com/anthropics/anthropic-sdk-go/v2">anthropic</a>.<a href="https://pkg.go.dev/github.com/anthropics/anthropic-sdk-go/v2#BetaClaudeTagDeletedBundleDomain">BetaClaudeTagDeletedBundleDomain</a>, <a href="https://pkg.go.dev/builtin#error">error</a>)</code>

##### Targets

Params Types:

- <a href="https://pkg.go.dev/github.com/anthropics/anthropic-sdk-go/v2">anthropic</a>.<a href="https://pkg.go.dev/github.com/anthropics/anthropic-sdk-go/v2#BetaClaudeTagBundleTargetCreateUnionParam">BetaClaudeTagBundleTargetCreateUnionParam</a>
- <a href="https://pkg.go.dev/github.com/anthropics/anthropic-sdk-go/v2">anthropic</a>.<a href="https://pkg.go.dev/github.com/anthropics/anthropic-sdk-go/v2#BetaClaudeTagSlackChannelBundleTargetCreateParam">BetaClaudeTagSlackChannelBundleTargetCreateParam</a>
- <a href="https://pkg.go.dev/github.com/anthropics/anthropic-sdk-go/v2">anthropic</a>.<a href="https://pkg.go.dev/github.com/anthropics/anthropic-sdk-go/v2#BetaClaudeTagSlackWorkspaceBundleTargetCreateParam">BetaClaudeTagSlackWorkspaceBundleTargetCreateParam</a>

Response Types:

- <a href="https://pkg.go.dev/github.com/anthropics/anthropic-sdk-go/v2">anthropic</a>.<a href="https://pkg.go.dev/github.com/anthropics/anthropic-sdk-go/v2#BetaClaudeTagBundleTargetUnion">BetaClaudeTagBundleTargetUnion</a>
- <a href="https://pkg.go.dev/github.com/anthropics/anthropic-sdk-go/v2">anthropic</a>.<a href="https://pkg.go.dev/github.com/anthropics/anthropic-sdk-go/v2#BetaClaudeTagDeletedBundleTarget">BetaClaudeTagDeletedBundleTarget</a>
- <a href="https://pkg.go.dev/github.com/anthropics/anthropic-sdk-go/v2">anthropic</a>.<a href="https://pkg.go.dev/github.com/anthropics/anthropic-sdk-go/v2#BetaClaudeTagSlackChannelBundleTarget">BetaClaudeTagSlackChannelBundleTarget</a>
- <a href="https://pkg.go.dev/github.com/anthropics/anthropic-sdk-go/v2">anthropic</a>.<a href="https://pkg.go.dev/github.com/anthropics/anthropic-sdk-go/v2#BetaClaudeTagSlackWorkspaceBundleTarget">BetaClaudeTagSlackWorkspaceBundleTarget</a>

Methods:

- <code title="post /v1/organizations/claude_tag/bundles/{bundle_id}/targets">client.Beta.Organization.ClaudeTag.Bundles.Targets.<a href="https://pkg.go.dev/github.com/anthropics/anthropic-sdk-go/v2#BetaOrganizationClaudeTagBundleTargetService.New">New</a>(ctx <a href="https://pkg.go.dev/context">context</a>.<a href="https://pkg.go.dev/context#Context">Context</a>, bundleID <a href="https://pkg.go.dev/builtin#string">string</a>, params <a href="https://pkg.go.dev/github.com/anthropics/anthropic-sdk-go/v2">anthropic</a>.<a href="https://pkg.go.dev/github.com/anthropics/anthropic-sdk-go/v2#BetaOrganizationClaudeTagBundleTargetNewParams">BetaOrganizationClaudeTagBundleTargetNewParams</a>) (\*<a href="https://pkg.go.dev/github.com/anthropics/anthropic-sdk-go/v2">anthropic</a>.<a href="https://pkg.go.dev/github.com/anthropics/anthropic-sdk-go/v2#BetaClaudeTagBundleTargetUnion">BetaClaudeTagBundleTargetUnion</a>, <a href="https://pkg.go.dev/builtin#error">error</a>)</code>
- <code title="get /v1/organizations/claude_tag/bundles/{bundle_id}/targets/{target_id}">client.Beta.Organization.ClaudeTag.Bundles.Targets.<a href="https://pkg.go.dev/github.com/anthropics/anthropic-sdk-go/v2#BetaOrganizationClaudeTagBundleTargetService.Get">Get</a>(ctx <a href="https://pkg.go.dev/context">context</a>.<a href="https://pkg.go.dev/context#Context">Context</a>, targetID <a href="https://pkg.go.dev/builtin#string">string</a>, params <a href="https://pkg.go.dev/github.com/anthropics/anthropic-sdk-go/v2">anthropic</a>.<a href="https://pkg.go.dev/github.com/anthropics/anthropic-sdk-go/v2#BetaOrganizationClaudeTagBundleTargetGetParams">BetaOrganizationClaudeTagBundleTargetGetParams</a>) (\*<a href="https://pkg.go.dev/github.com/anthropics/anthropic-sdk-go/v2">anthropic</a>.<a href="https://pkg.go.dev/github.com/anthropics/anthropic-sdk-go/v2#BetaClaudeTagBundleTargetUnion">BetaClaudeTagBundleTargetUnion</a>, <a href="https://pkg.go.dev/builtin#error">error</a>)</code>
- <code title="get /v1/organizations/claude_tag/bundles/{bundle_id}/targets">client.Beta.Organization.ClaudeTag.Bundles.Targets.<a href="https://pkg.go.dev/github.com/anthropics/anthropic-sdk-go/v2#BetaOrganizationClaudeTagBundleTargetService.List">List</a>(ctx <a href="https://pkg.go.dev/context">context</a>.<a href="https://pkg.go.dev/context#Context">Context</a>, bundleID <a href="https://pkg.go.dev/builtin#string">string</a>, params <a href="https://pkg.go.dev/github.com/anthropics/anthropic-sdk-go/v2">anthropic</a>.<a href="https://pkg.go.dev/github.com/anthropics/anthropic-sdk-go/v2#BetaOrganizationClaudeTagBundleTargetListParams">BetaOrganizationClaudeTagBundleTargetListParams</a>) (\*<a href="https://pkg.go.dev/github.com/anthropics/anthropic-sdk-go/v2/packages/pagination">pagination</a>.<a href="https://pkg.go.dev/github.com/anthropics/anthropic-sdk-go/v2/packages/pagination#PageCursor">PageCursor</a>[<a href="https://pkg.go.dev/github.com/anthropics/anthropic-sdk-go/v2">anthropic</a>.<a href="https://pkg.go.dev/github.com/anthropics/anthropic-sdk-go/v2#BetaClaudeTagBundleTargetUnion">BetaClaudeTagBundleTargetUnion</a>], <a href="https://pkg.go.dev/builtin#error">error</a>)</code>
- <code title="delete /v1/organizations/claude_tag/bundles/{bundle_id}/targets/{target_id}">client.Beta.Organization.ClaudeTag.Bundles.Targets.<a href="https://pkg.go.dev/github.com/anthropics/anthropic-sdk-go/v2#BetaOrganizationClaudeTagBundleTargetService.Delete">Delete</a>(ctx <a href="https://pkg.go.dev/context">context</a>.<a href="https://pkg.go.dev/context#Context">Context</a>, targetID <a href="https://pkg.go.dev/builtin#string">string</a>, params <a href="https://pkg.go.dev/github.com/anthropics/anthropic-sdk-go/v2">anthropic</a>.<a href="https://pkg.go.dev/github.com/anthropics/anthropic-sdk-go/v2#BetaOrganizationClaudeTagBundleTargetDeleteParams">BetaOrganizationClaudeTagBundleTargetDeleteParams</a>) (\*<a href="https://pkg.go.dev/github.com/anthropics/anthropic-sdk-go/v2">anthropic</a>.<a href="https://pkg.go.dev/github.com/anthropics/anthropic-sdk-go/v2#BetaClaudeTagDeletedBundleTarget">BetaClaudeTagDeletedBundleTarget</a>, <a href="https://pkg.go.dev/builtin#error">error</a>)</code>

## Bedrock

### Agents

Params Types:

- <a href="https://pkg.go.dev/github.com/anthropics/anthropic-sdk-go/v2">anthropic</a>.<a href="https://pkg.go.dev/github.com/anthropics/anthropic-sdk-go/v2#BetaManagedAgentsAWSAgentCoreGatewayMCPServerParams">BetaManagedAgentsAWSAgentCoreGatewayMCPServerParams</a>
- <a href="https://pkg.go.dev/github.com/anthropics/anthropic-sdk-go/v2">anthropic</a>.<a href="https://pkg.go.dev/github.com/anthropics/anthropic-sdk-go/v2#BetaManagedAgentsBedrockAgentToolParamsUnion">BetaManagedAgentsBedrockAgentToolParamsUnion</a>
- <a href="https://pkg.go.dev/github.com/anthropics/anthropic-sdk-go/v2">anthropic</a>.<a href="https://pkg.go.dev/github.com/anthropics/anthropic-sdk-go/v2#BetaManagedAgentsBedrockExecutionIdentityParamsUnion">BetaManagedAgentsBedrockExecutionIdentityParamsUnion</a>
- <a href="https://pkg.go.dev/github.com/anthropics/anthropic-sdk-go/v2">anthropic</a>.<a href="https://pkg.go.dev/github.com/anthropics/anthropic-sdk-go/v2#BetaManagedAgentsBedrockModelConfigParams">BetaManagedAgentsBedrockModelConfigParams</a>
- <a href="https://pkg.go.dev/github.com/anthropics/anthropic-sdk-go/v2">anthropic</a>.<a href="https://pkg.go.dev/github.com/anthropics/anthropic-sdk-go/v2#BetaManagedAgentsBedrockMultiagentCoordinatorParams">BetaManagedAgentsBedrockMultiagentCoordinatorParams</a>
- <a href="https://pkg.go.dev/github.com/anthropics/anthropic-sdk-go/v2">anthropic</a>.<a href="https://pkg.go.dev/github.com/anthropics/anthropic-sdk-go/v2#BetaManagedAgentsBedrockMultiagentParamsUnion">BetaManagedAgentsBedrockMultiagentParamsUnion</a>
- <a href="https://pkg.go.dev/github.com/anthropics/anthropic-sdk-go/v2">anthropic</a>.<a href="https://pkg.go.dev/github.com/anthropics/anthropic-sdk-go/v2#BetaManagedAgentsBedrockMultiagentRosterEntryParamsUnion">BetaManagedAgentsBedrockMultiagentRosterEntryParamsUnion</a>
- <a href="https://pkg.go.dev/github.com/anthropics/anthropic-sdk-go/v2">anthropic</a>.<a href="https://pkg.go.dev/github.com/anthropics/anthropic-sdk-go/v2#BetaManagedAgentsGatewayMCPServerParamsUnion">BetaManagedAgentsGatewayMCPServerParamsUnion</a>
- <a href="https://pkg.go.dev/github.com/anthropics/anthropic-sdk-go/v2">anthropic</a>.<a href="https://pkg.go.dev/github.com/anthropics/anthropic-sdk-go/v2#BetaManagedAgentsMemoryToolConfigParams">BetaManagedAgentsMemoryToolConfigParams</a>
- <a href="https://pkg.go.dev/github.com/anthropics/anthropic-sdk-go/v2">anthropic</a>.<a href="https://pkg.go.dev/github.com/anthropics/anthropic-sdk-go/v2#BetaManagedAgentsMemoryToolName">BetaManagedAgentsMemoryToolName</a>
- <a href="https://pkg.go.dev/github.com/anthropics/anthropic-sdk-go/v2">anthropic</a>.<a href="https://pkg.go.dev/github.com/anthropics/anthropic-sdk-go/v2#BetaManagedAgentsMemoryToolset20261030Params">BetaManagedAgentsMemoryToolset20261030Params</a>
- <a href="https://pkg.go.dev/github.com/anthropics/anthropic-sdk-go/v2">anthropic</a>.<a href="https://pkg.go.dev/github.com/anthropics/anthropic-sdk-go/v2#BetaManagedAgentsS3MountSkillParams">BetaManagedAgentsS3MountSkillParams</a>
- <a href="https://pkg.go.dev/github.com/anthropics/anthropic-sdk-go/v2">anthropic</a>.<a href="https://pkg.go.dev/github.com/anthropics/anthropic-sdk-go/v2#BetaManagedAgentsSandboxPathSkillParams">BetaManagedAgentsSandboxPathSkillParams</a>
- <a href="https://pkg.go.dev/github.com/anthropics/anthropic-sdk-go/v2">anthropic</a>.<a href="https://pkg.go.dev/github.com/anthropics/anthropic-sdk-go/v2#BetaManagedAgentsSandboxSkillParamsUnion">BetaManagedAgentsSandboxSkillParamsUnion</a>

Response Types:

- <a href="https://pkg.go.dev/github.com/anthropics/anthropic-sdk-go/v2">anthropic</a>.<a href="https://pkg.go.dev/github.com/anthropics/anthropic-sdk-go/v2#BetaManagedAgentsAWSAgentCoreGatewayMCPServer">BetaManagedAgentsAWSAgentCoreGatewayMCPServer</a>
- <a href="https://pkg.go.dev/github.com/anthropics/anthropic-sdk-go/v2">anthropic</a>.<a href="https://pkg.go.dev/github.com/anthropics/anthropic-sdk-go/v2#BetaManagedAgentsBedrockAgent">BetaManagedAgentsBedrockAgent</a>
- <a href="https://pkg.go.dev/github.com/anthropics/anthropic-sdk-go/v2">anthropic</a>.<a href="https://pkg.go.dev/github.com/anthropics/anthropic-sdk-go/v2#BetaManagedAgentsBedrockAgentListItem">BetaManagedAgentsBedrockAgentListItem</a>
- <a href="https://pkg.go.dev/github.com/anthropics/anthropic-sdk-go/v2">anthropic</a>.<a href="https://pkg.go.dev/github.com/anthropics/anthropic-sdk-go/v2#BetaManagedAgentsBedrockAgentListItemModel">BetaManagedAgentsBedrockAgentListItemModel</a>
- <a href="https://pkg.go.dev/github.com/anthropics/anthropic-sdk-go/v2">anthropic</a>.<a href="https://pkg.go.dev/github.com/anthropics/anthropic-sdk-go/v2#BetaManagedAgentsBedrockAgentToolUnion">BetaManagedAgentsBedrockAgentToolUnion</a>
- <a href="https://pkg.go.dev/github.com/anthropics/anthropic-sdk-go/v2">anthropic</a>.<a href="https://pkg.go.dev/github.com/anthropics/anthropic-sdk-go/v2#BetaManagedAgentsBedrockExecutionIdentityUnion">BetaManagedAgentsBedrockExecutionIdentityUnion</a>
- <a href="https://pkg.go.dev/github.com/anthropics/anthropic-sdk-go/v2">anthropic</a>.<a href="https://pkg.go.dev/github.com/anthropics/anthropic-sdk-go/v2#BetaManagedAgentsBedrockMultiagentUnion">BetaManagedAgentsBedrockMultiagentUnion</a>
- <a href="https://pkg.go.dev/github.com/anthropics/anthropic-sdk-go/v2">anthropic</a>.<a href="https://pkg.go.dev/github.com/anthropics/anthropic-sdk-go/v2#BetaManagedAgentsBedrockMultiagentCoordinator">BetaManagedAgentsBedrockMultiagentCoordinator</a>
- <a href="https://pkg.go.dev/github.com/anthropics/anthropic-sdk-go/v2">anthropic</a>.<a href="https://pkg.go.dev/github.com/anthropics/anthropic-sdk-go/v2#BetaManagedAgentsBedrockMultiagentRosterEntryUnion">BetaManagedAgentsBedrockMultiagentRosterEntryUnion</a>
- <a href="https://pkg.go.dev/github.com/anthropics/anthropic-sdk-go/v2">anthropic</a>.<a href="https://pkg.go.dev/github.com/anthropics/anthropic-sdk-go/v2#BetaManagedAgentsCallerIdentityUnion">BetaManagedAgentsCallerIdentityUnion</a>
- <a href="https://pkg.go.dev/github.com/anthropics/anthropic-sdk-go/v2">anthropic</a>.<a href="https://pkg.go.dev/github.com/anthropics/anthropic-sdk-go/v2#BetaManagedAgentsGatewayMCPServerUnion">BetaManagedAgentsGatewayMCPServerUnion</a>
- <a href="https://pkg.go.dev/github.com/anthropics/anthropic-sdk-go/v2">anthropic</a>.<a href="https://pkg.go.dev/github.com/anthropics/anthropic-sdk-go/v2#BetaManagedAgentsIAMUserActor">BetaManagedAgentsIAMUserActor</a>
- <a href="https://pkg.go.dev/github.com/anthropics/anthropic-sdk-go/v2">anthropic</a>.<a href="https://pkg.go.dev/github.com/anthropics/anthropic-sdk-go/v2#BetaManagedAgentsMemoryToolConfig">BetaManagedAgentsMemoryToolConfig</a>
- <a href="https://pkg.go.dev/github.com/anthropics/anthropic-sdk-go/v2">anthropic</a>.<a href="https://pkg.go.dev/github.com/anthropics/anthropic-sdk-go/v2#BetaManagedAgentsMemoryToolName">BetaManagedAgentsMemoryToolName</a>
- <a href="https://pkg.go.dev/github.com/anthropics/anthropic-sdk-go/v2">anthropic</a>.<a href="https://pkg.go.dev/github.com/anthropics/anthropic-sdk-go/v2#BetaManagedAgentsMemoryToolset20261030">BetaManagedAgentsMemoryToolset20261030</a>
- <a href="https://pkg.go.dev/github.com/anthropics/anthropic-sdk-go/v2">anthropic</a>.<a href="https://pkg.go.dev/github.com/anthropics/anthropic-sdk-go/v2#BetaManagedAgentsPersonActor">BetaManagedAgentsPersonActor</a>
- <a href="https://pkg.go.dev/github.com/anthropics/anthropic-sdk-go/v2">anthropic</a>.<a href="https://pkg.go.dev/github.com/anthropics/anthropic-sdk-go/v2#BetaManagedAgentsRoleActor">BetaManagedAgentsRoleActor</a>
- <a href="https://pkg.go.dev/github.com/anthropics/anthropic-sdk-go/v2">anthropic</a>.<a href="https://pkg.go.dev/github.com/anthropics/anthropic-sdk-go/v2#BetaManagedAgentsRootUserActor">BetaManagedAgentsRootUserActor</a>
- <a href="https://pkg.go.dev/github.com/anthropics/anthropic-sdk-go/v2">anthropic</a>.<a href="https://pkg.go.dev/github.com/anthropics/anthropic-sdk-go/v2#BetaManagedAgentsS3MountSkill">BetaManagedAgentsS3MountSkill</a>
- <a href="https://pkg.go.dev/github.com/anthropics/anthropic-sdk-go/v2">anthropic</a>.<a href="https://pkg.go.dev/github.com/anthropics/anthropic-sdk-go/v2#BetaManagedAgentsSandboxPathSkill">BetaManagedAgentsSandboxPathSkill</a>
- <a href="https://pkg.go.dev/github.com/anthropics/anthropic-sdk-go/v2">anthropic</a>.<a href="https://pkg.go.dev/github.com/anthropics/anthropic-sdk-go/v2#BetaManagedAgentsSandboxSkillUnion">BetaManagedAgentsSandboxSkillUnion</a>

Methods:

- <code title="post /v1/agents">client.Beta.Bedrock.Agents.<a href="https://pkg.go.dev/github.com/anthropics/anthropic-sdk-go/v2#BetaBedrockAgentService.New">New</a>(ctx <a href="https://pkg.go.dev/context">context</a>.<a href="https://pkg.go.dev/context#Context">Context</a>, params <a href="https://pkg.go.dev/github.com/anthropics/anthropic-sdk-go/v2">anthropic</a>.<a href="https://pkg.go.dev/github.com/anthropics/anthropic-sdk-go/v2#BetaBedrockAgentNewParams">BetaBedrockAgentNewParams</a>) (\*<a href="https://pkg.go.dev/github.com/anthropics/anthropic-sdk-go/v2">anthropic</a>.<a href="https://pkg.go.dev/github.com/anthropics/anthropic-sdk-go/v2#BetaManagedAgentsBedrockAgent">BetaManagedAgentsBedrockAgent</a>, <a href="https://pkg.go.dev/builtin#error">error</a>)</code>
- <code title="get /v1/agents/{agent_id}">client.Beta.Bedrock.Agents.<a href="https://pkg.go.dev/github.com/anthropics/anthropic-sdk-go/v2#BetaBedrockAgentService.Get">Get</a>(ctx <a href="https://pkg.go.dev/context">context</a>.<a href="https://pkg.go.dev/context#Context">Context</a>, agentID <a href="https://pkg.go.dev/builtin#string">string</a>, params <a href="https://pkg.go.dev/github.com/anthropics/anthropic-sdk-go/v2">anthropic</a>.<a href="https://pkg.go.dev/github.com/anthropics/anthropic-sdk-go/v2#BetaBedrockAgentGetParams">BetaBedrockAgentGetParams</a>) (\*<a href="https://pkg.go.dev/github.com/anthropics/anthropic-sdk-go/v2">anthropic</a>.<a href="https://pkg.go.dev/github.com/anthropics/anthropic-sdk-go/v2#BetaManagedAgentsBedrockAgent">BetaManagedAgentsBedrockAgent</a>, <a href="https://pkg.go.dev/builtin#error">error</a>)</code>
- <code title="post /v1/agents/{agent_id}">client.Beta.Bedrock.Agents.<a href="https://pkg.go.dev/github.com/anthropics/anthropic-sdk-go/v2#BetaBedrockAgentService.Update">Update</a>(ctx <a href="https://pkg.go.dev/context">context</a>.<a href="https://pkg.go.dev/context#Context">Context</a>, agentID <a href="https://pkg.go.dev/builtin#string">string</a>, params <a href="https://pkg.go.dev/github.com/anthropics/anthropic-sdk-go/v2">anthropic</a>.<a href="https://pkg.go.dev/github.com/anthropics/anthropic-sdk-go/v2#BetaBedrockAgentUpdateParams">BetaBedrockAgentUpdateParams</a>) (\*<a href="https://pkg.go.dev/github.com/anthropics/anthropic-sdk-go/v2">anthropic</a>.<a href="https://pkg.go.dev/github.com/anthropics/anthropic-sdk-go/v2#BetaManagedAgentsBedrockAgent">BetaManagedAgentsBedrockAgent</a>, <a href="https://pkg.go.dev/builtin#error">error</a>)</code>
- <code title="get /v1/agents">client.Beta.Bedrock.Agents.<a href="https://pkg.go.dev/github.com/anthropics/anthropic-sdk-go/v2#BetaBedrockAgentService.List">List</a>(ctx <a href="https://pkg.go.dev/context">context</a>.<a href="https://pkg.go.dev/context#Context">Context</a>, params <a href="https://pkg.go.dev/github.com/anthropics/anthropic-sdk-go/v2">anthropic</a>.<a href="https://pkg.go.dev/github.com/anthropics/anthropic-sdk-go/v2#BetaBedrockAgentListParams">BetaBedrockAgentListParams</a>) (\*<a href="https://pkg.go.dev/github.com/anthropics/anthropic-sdk-go/v2/packages/pagination">pagination</a>.<a href="https://pkg.go.dev/github.com/anthropics/anthropic-sdk-go/v2/packages/pagination#PageCursor">PageCursor</a>[<a href="https://pkg.go.dev/github.com/anthropics/anthropic-sdk-go/v2">anthropic</a>.<a href="https://pkg.go.dev/github.com/anthropics/anthropic-sdk-go/v2#BetaManagedAgentsBedrockAgentListItem">BetaManagedAgentsBedrockAgentListItem</a>], <a href="https://pkg.go.dev/builtin#error">error</a>)</code>
- <code title="post /v1/agents/{agent_id}/archive">client.Beta.Bedrock.Agents.<a href="https://pkg.go.dev/github.com/anthropics/anthropic-sdk-go/v2#BetaBedrockAgentService.Archive">Archive</a>(ctx <a href="https://pkg.go.dev/context">context</a>.<a href="https://pkg.go.dev/context#Context">Context</a>, agentID <a href="https://pkg.go.dev/builtin#string">string</a>, body <a href="https://pkg.go.dev/github.com/anthropics/anthropic-sdk-go/v2">anthropic</a>.<a href="https://pkg.go.dev/github.com/anthropics/anthropic-sdk-go/v2#BetaBedrockAgentArchiveParams">BetaBedrockAgentArchiveParams</a>) (\*<a href="https://pkg.go.dev/github.com/anthropics/anthropic-sdk-go/v2">anthropic</a>.<a href="https://pkg.go.dev/github.com/anthropics/anthropic-sdk-go/v2#BetaManagedAgentsBedrockAgent">BetaManagedAgentsBedrockAgent</a>, <a href="https://pkg.go.dev/builtin#error">error</a>)</code>

#### Versions

Methods:

- <code title="get /v1/agents/{agent_id}/versions">client.Beta.Bedrock.Agents.Versions.<a href="https://pkg.go.dev/github.com/anthropics/anthropic-sdk-go/v2#BetaBedrockAgentVersionService.List">List</a>(ctx <a href="https://pkg.go.dev/context">context</a>.<a href="https://pkg.go.dev/context#Context">Context</a>, agentID <a href="https://pkg.go.dev/builtin#string">string</a>, params <a href="https://pkg.go.dev/github.com/anthropics/anthropic-sdk-go/v2">anthropic</a>.<a href="https://pkg.go.dev/github.com/anthropics/anthropic-sdk-go/v2#BetaBedrockAgentVersionListParams">BetaBedrockAgentVersionListParams</a>) (\*<a href="https://pkg.go.dev/github.com/anthropics/anthropic-sdk-go/v2/packages/pagination">pagination</a>.<a href="https://pkg.go.dev/github.com/anthropics/anthropic-sdk-go/v2/packages/pagination#PageCursor">PageCursor</a>[<a href="https://pkg.go.dev/github.com/anthropics/anthropic-sdk-go/v2">anthropic</a>.<a href="https://pkg.go.dev/github.com/anthropics/anthropic-sdk-go/v2#BetaManagedAgentsBedrockAgentListItem">BetaManagedAgentsBedrockAgentListItem</a>], <a href="https://pkg.go.dev/builtin#error">error</a>)</code>

### Sessions

Params Types:

- <a href="https://pkg.go.dev/github.com/anthropics/anthropic-sdk-go/v2">anthropic</a>.<a href="https://pkg.go.dev/github.com/anthropics/anthropic-sdk-go/v2#BetaManagedAgentsBedrockAgentWithOverridesParams">BetaManagedAgentsBedrockAgentWithOverridesParams</a>
- <a href="https://pkg.go.dev/github.com/anthropics/anthropic-sdk-go/v2">anthropic</a>.<a href="https://pkg.go.dev/github.com/anthropics/anthropic-sdk-go/v2#BetaManagedAgentsBedrockDeltaType">BetaManagedAgentsBedrockDeltaType</a>
- <a href="https://pkg.go.dev/github.com/anthropics/anthropic-sdk-go/v2">anthropic</a>.<a href="https://pkg.go.dev/github.com/anthropics/anthropic-sdk-go/v2#BetaManagedAgentsBedrockSessionAgentUpdateParam">BetaManagedAgentsBedrockSessionAgentUpdateParam</a>
- <a href="https://pkg.go.dev/github.com/anthropics/anthropic-sdk-go/v2">anthropic</a>.<a href="https://pkg.go.dev/github.com/anthropics/anthropic-sdk-go/v2#BetaManagedAgentsBedrockSessionInitialEventParamsUnion">BetaManagedAgentsBedrockSessionInitialEventParamsUnion</a>
- <a href="https://pkg.go.dev/github.com/anthropics/anthropic-sdk-go/v2">anthropic</a>.<a href="https://pkg.go.dev/github.com/anthropics/anthropic-sdk-go/v2#BetaManagedAgentsBedrockSessionResourceParamsUnion">BetaManagedAgentsBedrockSessionResourceParamsUnion</a>
- <a href="https://pkg.go.dev/github.com/anthropics/anthropic-sdk-go/v2">anthropic</a>.<a href="https://pkg.go.dev/github.com/anthropics/anthropic-sdk-go/v2#BetaManagedAgentsS3MountResourceParams">BetaManagedAgentsS3MountResourceParams</a>
- <a href="https://pkg.go.dev/github.com/anthropics/anthropic-sdk-go/v2">anthropic</a>.<a href="https://pkg.go.dev/github.com/anthropics/anthropic-sdk-go/v2#BetaManagedAgentsS3ObjectResourceParams">BetaManagedAgentsS3ObjectResourceParams</a>
- <a href="https://pkg.go.dev/github.com/anthropics/anthropic-sdk-go/v2">anthropic</a>.<a href="https://pkg.go.dev/github.com/anthropics/anthropic-sdk-go/v2#BetaManagedAgentsSandboxPathResourceParams">BetaManagedAgentsSandboxPathResourceParams</a>

Response Types:

- <a href="https://pkg.go.dev/github.com/anthropics/anthropic-sdk-go/v2">anthropic</a>.<a href="https://pkg.go.dev/github.com/anthropics/anthropic-sdk-go/v2#BetaManagedAgentsBedrockMemoryStoreResource">BetaManagedAgentsBedrockMemoryStoreResource</a>
- <a href="https://pkg.go.dev/github.com/anthropics/anthropic-sdk-go/v2">anthropic</a>.<a href="https://pkg.go.dev/github.com/anthropics/anthropic-sdk-go/v2#BetaManagedAgentsBedrockSession">BetaManagedAgentsBedrockSession</a>
- <a href="https://pkg.go.dev/github.com/anthropics/anthropic-sdk-go/v2">anthropic</a>.<a href="https://pkg.go.dev/github.com/anthropics/anthropic-sdk-go/v2#BetaManagedAgentsBedrockSessionAgent">BetaManagedAgentsBedrockSessionAgent</a>
- <a href="https://pkg.go.dev/github.com/anthropics/anthropic-sdk-go/v2">anthropic</a>.<a href="https://pkg.go.dev/github.com/anthropics/anthropic-sdk-go/v2#BetaManagedAgentsBedrockSessionListItem">BetaManagedAgentsBedrockSessionListItem</a>
- <a href="https://pkg.go.dev/github.com/anthropics/anthropic-sdk-go/v2">anthropic</a>.<a href="https://pkg.go.dev/github.com/anthropics/anthropic-sdk-go/v2#BetaManagedAgentsBedrockSessionListItemAgent">BetaManagedAgentsBedrockSessionListItemAgent</a>
- <a href="https://pkg.go.dev/github.com/anthropics/anthropic-sdk-go/v2">anthropic</a>.<a href="https://pkg.go.dev/github.com/anthropics/anthropic-sdk-go/v2#BetaManagedAgentsBedrockSessionListItemMemoryStoreResource">BetaManagedAgentsBedrockSessionListItemMemoryStoreResource</a>
- <a href="https://pkg.go.dev/github.com/anthropics/anthropic-sdk-go/v2">anthropic</a>.<a href="https://pkg.go.dev/github.com/anthropics/anthropic-sdk-go/v2#BetaManagedAgentsBedrockSessionListItemResourceUnion">BetaManagedAgentsBedrockSessionListItemResourceUnion</a>
- <a href="https://pkg.go.dev/github.com/anthropics/anthropic-sdk-go/v2">anthropic</a>.<a href="https://pkg.go.dev/github.com/anthropics/anthropic-sdk-go/v2#BetaManagedAgentsBedrockSessionListItemUsage">BetaManagedAgentsBedrockSessionListItemUsage</a>
- <a href="https://pkg.go.dev/github.com/anthropics/anthropic-sdk-go/v2">anthropic</a>.<a href="https://pkg.go.dev/github.com/anthropics/anthropic-sdk-go/v2#BetaManagedAgentsBedrockSessionMultiagentUnion">BetaManagedAgentsBedrockSessionMultiagentUnion</a>
- <a href="https://pkg.go.dev/github.com/anthropics/anthropic-sdk-go/v2">anthropic</a>.<a href="https://pkg.go.dev/github.com/anthropics/anthropic-sdk-go/v2#BetaManagedAgentsBedrockSessionMultiagentCoordinator">BetaManagedAgentsBedrockSessionMultiagentCoordinator</a>
- <a href="https://pkg.go.dev/github.com/anthropics/anthropic-sdk-go/v2">anthropic</a>.<a href="https://pkg.go.dev/github.com/anthropics/anthropic-sdk-go/v2#BetaManagedAgentsBedrockSessionResourceUnion">BetaManagedAgentsBedrockSessionResourceUnion</a>
- <a href="https://pkg.go.dev/github.com/anthropics/anthropic-sdk-go/v2">anthropic</a>.<a href="https://pkg.go.dev/github.com/anthropics/anthropic-sdk-go/v2#BetaManagedAgentsBedrockSessionRosterEntryUnion">BetaManagedAgentsBedrockSessionRosterEntryUnion</a>
- <a href="https://pkg.go.dev/github.com/anthropics/anthropic-sdk-go/v2">anthropic</a>.<a href="https://pkg.go.dev/github.com/anthropics/anthropic-sdk-go/v2#BetaManagedAgentsBedrockSessionThreadAgent">BetaManagedAgentsBedrockSessionThreadAgent</a>
- <a href="https://pkg.go.dev/github.com/anthropics/anthropic-sdk-go/v2">anthropic</a>.<a href="https://pkg.go.dev/github.com/anthropics/anthropic-sdk-go/v2#BetaManagedAgentsBedrockSessionUpdatedEvent">BetaManagedAgentsBedrockSessionUpdatedEvent</a>
- <a href="https://pkg.go.dev/github.com/anthropics/anthropic-sdk-go/v2">anthropic</a>.<a href="https://pkg.go.dev/github.com/anthropics/anthropic-sdk-go/v2#BetaManagedAgentsBedrockSystemMessageEvent">BetaManagedAgentsBedrockSystemMessageEvent</a>
- <a href="https://pkg.go.dev/github.com/anthropics/anthropic-sdk-go/v2">anthropic</a>.<a href="https://pkg.go.dev/github.com/anthropics/anthropic-sdk-go/v2#BetaManagedAgentsS3MountResource">BetaManagedAgentsS3MountResource</a>
- <a href="https://pkg.go.dev/github.com/anthropics/anthropic-sdk-go/v2">anthropic</a>.<a href="https://pkg.go.dev/github.com/anthropics/anthropic-sdk-go/v2#BetaManagedAgentsS3ObjectResource">BetaManagedAgentsS3ObjectResource</a>
- <a href="https://pkg.go.dev/github.com/anthropics/anthropic-sdk-go/v2">anthropic</a>.<a href="https://pkg.go.dev/github.com/anthropics/anthropic-sdk-go/v2#BetaManagedAgentsSandboxPathResource">BetaManagedAgentsSandboxPathResource</a>

Methods:

- <code title="post /v1/sessions">client.Beta.Bedrock.Sessions.<a href="https://pkg.go.dev/github.com/anthropics/anthropic-sdk-go/v2#BetaBedrockSessionService.New">New</a>(ctx <a href="https://pkg.go.dev/context">context</a>.<a href="https://pkg.go.dev/context#Context">Context</a>, params <a href="https://pkg.go.dev/github.com/anthropics/anthropic-sdk-go/v2">anthropic</a>.<a href="https://pkg.go.dev/github.com/anthropics/anthropic-sdk-go/v2#BetaBedrockSessionNewParams">BetaBedrockSessionNewParams</a>) (\*<a href="https://pkg.go.dev/github.com/anthropics/anthropic-sdk-go/v2">anthropic</a>.<a href="https://pkg.go.dev/github.com/anthropics/anthropic-sdk-go/v2#BetaManagedAgentsBedrockSession">BetaManagedAgentsBedrockSession</a>, <a href="https://pkg.go.dev/builtin#error">error</a>)</code>
- <code title="get /v1/sessions/{session_id}">client.Beta.Bedrock.Sessions.<a href="https://pkg.go.dev/github.com/anthropics/anthropic-sdk-go/v2#BetaBedrockSessionService.Get">Get</a>(ctx <a href="https://pkg.go.dev/context">context</a>.<a href="https://pkg.go.dev/context#Context">Context</a>, sessionID <a href="https://pkg.go.dev/builtin#string">string</a>, query <a href="https://pkg.go.dev/github.com/anthropics/anthropic-sdk-go/v2">anthropic</a>.<a href="https://pkg.go.dev/github.com/anthropics/anthropic-sdk-go/v2#BetaBedrockSessionGetParams">BetaBedrockSessionGetParams</a>) (\*<a href="https://pkg.go.dev/github.com/anthropics/anthropic-sdk-go/v2">anthropic</a>.<a href="https://pkg.go.dev/github.com/anthropics/anthropic-sdk-go/v2#BetaManagedAgentsBedrockSession">BetaManagedAgentsBedrockSession</a>, <a href="https://pkg.go.dev/builtin#error">error</a>)</code>
- <code title="post /v1/sessions/{session_id}">client.Beta.Bedrock.Sessions.<a href="https://pkg.go.dev/github.com/anthropics/anthropic-sdk-go/v2#BetaBedrockSessionService.Update">Update</a>(ctx <a href="https://pkg.go.dev/context">context</a>.<a href="https://pkg.go.dev/context#Context">Context</a>, sessionID <a href="https://pkg.go.dev/builtin#string">string</a>, params <a href="https://pkg.go.dev/github.com/anthropics/anthropic-sdk-go/v2">anthropic</a>.<a href="https://pkg.go.dev/github.com/anthropics/anthropic-sdk-go/v2#BetaBedrockSessionUpdateParams">BetaBedrockSessionUpdateParams</a>) (\*<a href="https://pkg.go.dev/github.com/anthropics/anthropic-sdk-go/v2">anthropic</a>.<a href="https://pkg.go.dev/github.com/anthropics/anthropic-sdk-go/v2#BetaManagedAgentsBedrockSession">BetaManagedAgentsBedrockSession</a>, <a href="https://pkg.go.dev/builtin#error">error</a>)</code>
- <code title="get /v1/sessions">client.Beta.Bedrock.Sessions.<a href="https://pkg.go.dev/github.com/anthropics/anthropic-sdk-go/v2#BetaBedrockSessionService.List">List</a>(ctx <a href="https://pkg.go.dev/context">context</a>.<a href="https://pkg.go.dev/context#Context">Context</a>, params <a href="https://pkg.go.dev/github.com/anthropics/anthropic-sdk-go/v2">anthropic</a>.<a href="https://pkg.go.dev/github.com/anthropics/anthropic-sdk-go/v2#BetaBedrockSessionListParams">BetaBedrockSessionListParams</a>) (\*<a href="https://pkg.go.dev/github.com/anthropics/anthropic-sdk-go/v2/packages/pagination">pagination</a>.<a href="https://pkg.go.dev/github.com/anthropics/anthropic-sdk-go/v2/packages/pagination#BidirectionalPageCursor">BidirectionalPageCursor</a>[<a href="https://pkg.go.dev/github.com/anthropics/anthropic-sdk-go/v2">anthropic</a>.<a href="https://pkg.go.dev/github.com/anthropics/anthropic-sdk-go/v2#BetaManagedAgentsBedrockSessionListItem">BetaManagedAgentsBedrockSessionListItem</a>], <a href="https://pkg.go.dev/builtin#error">error</a>)</code>
- <code title="delete /v1/sessions/{session_id}">client.Beta.Bedrock.Sessions.<a href="https://pkg.go.dev/github.com/anthropics/anthropic-sdk-go/v2#BetaBedrockSessionService.Delete">Delete</a>(ctx <a href="https://pkg.go.dev/context">context</a>.<a href="https://pkg.go.dev/context#Context">Context</a>, sessionID <a href="https://pkg.go.dev/builtin#string">string</a>, body <a href="https://pkg.go.dev/github.com/anthropics/anthropic-sdk-go/v2">anthropic</a>.<a href="https://pkg.go.dev/github.com/anthropics/anthropic-sdk-go/v2#BetaBedrockSessionDeleteParams">BetaBedrockSessionDeleteParams</a>) (\*<a href="https://pkg.go.dev/github.com/anthropics/anthropic-sdk-go/v2">anthropic</a>.<a href="https://pkg.go.dev/github.com/anthropics/anthropic-sdk-go/v2#BetaManagedAgentsDeletedSession">BetaManagedAgentsDeletedSession</a>, <a href="https://pkg.go.dev/builtin#error">error</a>)</code>
- <code title="post /v1/sessions/{session_id}/archive">client.Beta.Bedrock.Sessions.<a href="https://pkg.go.dev/github.com/anthropics/anthropic-sdk-go/v2#BetaBedrockSessionService.Archive">Archive</a>(ctx <a href="https://pkg.go.dev/context">context</a>.<a href="https://pkg.go.dev/context#Context">Context</a>, sessionID <a href="https://pkg.go.dev/builtin#string">string</a>, body <a href="https://pkg.go.dev/github.com/anthropics/anthropic-sdk-go/v2">anthropic</a>.<a href="https://pkg.go.dev/github.com/anthropics/anthropic-sdk-go/v2#BetaBedrockSessionArchiveParams">BetaBedrockSessionArchiveParams</a>) (\*<a href="https://pkg.go.dev/github.com/anthropics/anthropic-sdk-go/v2">anthropic</a>.<a href="https://pkg.go.dev/github.com/anthropics/anthropic-sdk-go/v2#BetaManagedAgentsBedrockSession">BetaManagedAgentsBedrockSession</a>, <a href="https://pkg.go.dev/builtin#error">error</a>)</code>

#### Events

Params Types:

- <a href="https://pkg.go.dev/github.com/anthropics/anthropic-sdk-go/v2">anthropic</a>.<a href="https://pkg.go.dev/github.com/anthropics/anthropic-sdk-go/v2#BetaManagedAgentsBedrockDocumentBlockParam">BetaManagedAgentsBedrockDocumentBlockParam</a>
- <a href="https://pkg.go.dev/github.com/anthropics/anthropic-sdk-go/v2">anthropic</a>.<a href="https://pkg.go.dev/github.com/anthropics/anthropic-sdk-go/v2#BetaManagedAgentsBedrockDocumentSourceUnionParam">BetaManagedAgentsBedrockDocumentSourceUnionParam</a>
- <a href="https://pkg.go.dev/github.com/anthropics/anthropic-sdk-go/v2">anthropic</a>.<a href="https://pkg.go.dev/github.com/anthropics/anthropic-sdk-go/v2#BetaManagedAgentsBedrockEventParamsUnion">BetaManagedAgentsBedrockEventParamsUnion</a>
- <a href="https://pkg.go.dev/github.com/anthropics/anthropic-sdk-go/v2">anthropic</a>.<a href="https://pkg.go.dev/github.com/anthropics/anthropic-sdk-go/v2#BetaManagedAgentsBedrockImageBlockParam">BetaManagedAgentsBedrockImageBlockParam</a>
- <a href="https://pkg.go.dev/github.com/anthropics/anthropic-sdk-go/v2">anthropic</a>.<a href="https://pkg.go.dev/github.com/anthropics/anthropic-sdk-go/v2#BetaManagedAgentsBedrockImageSourceUnionParam">BetaManagedAgentsBedrockImageSourceUnionParam</a>
- <a href="https://pkg.go.dev/github.com/anthropics/anthropic-sdk-go/v2">anthropic</a>.<a href="https://pkg.go.dev/github.com/anthropics/anthropic-sdk-go/v2#BetaManagedAgentsBedrockMCPElicitationAcceptParam">BetaManagedAgentsBedrockMCPElicitationAcceptParam</a>
- <a href="https://pkg.go.dev/github.com/anthropics/anthropic-sdk-go/v2">anthropic</a>.<a href="https://pkg.go.dev/github.com/anthropics/anthropic-sdk-go/v2#BetaManagedAgentsBedrockMCPElicitationCancelParam">BetaManagedAgentsBedrockMCPElicitationCancelParam</a>
- <a href="https://pkg.go.dev/github.com/anthropics/anthropic-sdk-go/v2">anthropic</a>.<a href="https://pkg.go.dev/github.com/anthropics/anthropic-sdk-go/v2#BetaManagedAgentsBedrockMCPElicitationDeclineParam">BetaManagedAgentsBedrockMCPElicitationDeclineParam</a>
- <a href="https://pkg.go.dev/github.com/anthropics/anthropic-sdk-go/v2">anthropic</a>.<a href="https://pkg.go.dev/github.com/anthropics/anthropic-sdk-go/v2#BetaManagedAgentsBedrockMCPElicitationResponseUnionParam">BetaManagedAgentsBedrockMCPElicitationResponseUnionParam</a>
- <a href="https://pkg.go.dev/github.com/anthropics/anthropic-sdk-go/v2">anthropic</a>.<a href="https://pkg.go.dev/github.com/anthropics/anthropic-sdk-go/v2#BetaManagedAgentsBedrockSessionEventType">BetaManagedAgentsBedrockSessionEventType</a>
- <a href="https://pkg.go.dev/github.com/anthropics/anthropic-sdk-go/v2">anthropic</a>.<a href="https://pkg.go.dev/github.com/anthropics/anthropic-sdk-go/v2#BetaManagedAgentsBedrockUserContentBlockUnionParam">BetaManagedAgentsBedrockUserContentBlockUnionParam</a>
- <a href="https://pkg.go.dev/github.com/anthropics/anthropic-sdk-go/v2">anthropic</a>.<a href="https://pkg.go.dev/github.com/anthropics/anthropic-sdk-go/v2#BetaManagedAgentsBedrockUserMCPElicitationResponseEventParams">BetaManagedAgentsBedrockUserMCPElicitationResponseEventParams</a>
- <a href="https://pkg.go.dev/github.com/anthropics/anthropic-sdk-go/v2">anthropic</a>.<a href="https://pkg.go.dev/github.com/anthropics/anthropic-sdk-go/v2#BetaManagedAgentsBedrockUserMessageEventParams">BetaManagedAgentsBedrockUserMessageEventParams</a>

Response Types:

- <a href="https://pkg.go.dev/github.com/anthropics/anthropic-sdk-go/v2">anthropic</a>.<a href="https://pkg.go.dev/github.com/anthropics/anthropic-sdk-go/v2#BetaManagedAgentsBedrockAgentMCPElicitationEvent">BetaManagedAgentsBedrockAgentMCPElicitationEvent</a>
- <a href="https://pkg.go.dev/github.com/anthropics/anthropic-sdk-go/v2">anthropic</a>.<a href="https://pkg.go.dev/github.com/anthropics/anthropic-sdk-go/v2#BetaManagedAgentsBedrockAgentMCPToolResultEvent">BetaManagedAgentsBedrockAgentMCPToolResultEvent</a>
- <a href="https://pkg.go.dev/github.com/anthropics/anthropic-sdk-go/v2">anthropic</a>.<a href="https://pkg.go.dev/github.com/anthropics/anthropic-sdk-go/v2#BetaManagedAgentsBedrockAgentToolResultEvent">BetaManagedAgentsBedrockAgentToolResultEvent</a>
- <a href="https://pkg.go.dev/github.com/anthropics/anthropic-sdk-go/v2">anthropic</a>.<a href="https://pkg.go.dev/github.com/anthropics/anthropic-sdk-go/v2#BetaManagedAgentsBedrockInputEventUnion">BetaManagedAgentsBedrockInputEventUnion</a>
- <a href="https://pkg.go.dev/github.com/anthropics/anthropic-sdk-go/v2">anthropic</a>.<a href="https://pkg.go.dev/github.com/anthropics/anthropic-sdk-go/v2#BetaManagedAgentsBedrockMCPElicitationAccept">BetaManagedAgentsBedrockMCPElicitationAccept</a>
- <a href="https://pkg.go.dev/github.com/anthropics/anthropic-sdk-go/v2">anthropic</a>.<a href="https://pkg.go.dev/github.com/anthropics/anthropic-sdk-go/v2#BetaManagedAgentsBedrockMCPElicitationCancel">BetaManagedAgentsBedrockMCPElicitationCancel</a>
- <a href="https://pkg.go.dev/github.com/anthropics/anthropic-sdk-go/v2">anthropic</a>.<a href="https://pkg.go.dev/github.com/anthropics/anthropic-sdk-go/v2#BetaManagedAgentsBedrockMCPElicitationDecline">BetaManagedAgentsBedrockMCPElicitationDecline</a>
- <a href="https://pkg.go.dev/github.com/anthropics/anthropic-sdk-go/v2">anthropic</a>.<a href="https://pkg.go.dev/github.com/anthropics/anthropic-sdk-go/v2#BetaManagedAgentsBedrockMCPElicitationRequestUnion">BetaManagedAgentsBedrockMCPElicitationRequestUnion</a>
- <a href="https://pkg.go.dev/github.com/anthropics/anthropic-sdk-go/v2">anthropic</a>.<a href="https://pkg.go.dev/github.com/anthropics/anthropic-sdk-go/v2#BetaManagedAgentsBedrockMCPElicitationResponseUnion">BetaManagedAgentsBedrockMCPElicitationResponseUnion</a>
- <a href="https://pkg.go.dev/github.com/anthropics/anthropic-sdk-go/v2">anthropic</a>.<a href="https://pkg.go.dev/github.com/anthropics/anthropic-sdk-go/v2#BetaManagedAgentsBedrockMCPElicitationURLRequest">BetaManagedAgentsBedrockMCPElicitationURLRequest</a>
- <a href="https://pkg.go.dev/github.com/anthropics/anthropic-sdk-go/v2">anthropic</a>.<a href="https://pkg.go.dev/github.com/anthropics/anthropic-sdk-go/v2#BetaManagedAgentsBedrockSessionErrorEvent">BetaManagedAgentsBedrockSessionErrorEvent</a>
- <a href="https://pkg.go.dev/github.com/anthropics/anthropic-sdk-go/v2">anthropic</a>.<a href="https://pkg.go.dev/github.com/anthropics/anthropic-sdk-go/v2#BetaManagedAgentsBedrockSessionEventUnion">BetaManagedAgentsBedrockSessionEventUnion</a>
- <a href="https://pkg.go.dev/github.com/anthropics/anthropic-sdk-go/v2">anthropic</a>.<a href="https://pkg.go.dev/github.com/anthropics/anthropic-sdk-go/v2#BetaManagedAgentsBedrockUserCustomToolResultEvent">BetaManagedAgentsBedrockUserCustomToolResultEvent</a>
- <a href="https://pkg.go.dev/github.com/anthropics/anthropic-sdk-go/v2">anthropic</a>.<a href="https://pkg.go.dev/github.com/anthropics/anthropic-sdk-go/v2#BetaManagedAgentsBedrockUserDefineOutcomeEvent">BetaManagedAgentsBedrockUserDefineOutcomeEvent</a>
- <a href="https://pkg.go.dev/github.com/anthropics/anthropic-sdk-go/v2">anthropic</a>.<a href="https://pkg.go.dev/github.com/anthropics/anthropic-sdk-go/v2#BetaManagedAgentsBedrockUserInterruptEvent">BetaManagedAgentsBedrockUserInterruptEvent</a>
- <a href="https://pkg.go.dev/github.com/anthropics/anthropic-sdk-go/v2">anthropic</a>.<a href="https://pkg.go.dev/github.com/anthropics/anthropic-sdk-go/v2#BetaManagedAgentsBedrockUserMCPElicitationResponseEvent">BetaManagedAgentsBedrockUserMCPElicitationResponseEvent</a>
- <a href="https://pkg.go.dev/github.com/anthropics/anthropic-sdk-go/v2">anthropic</a>.<a href="https://pkg.go.dev/github.com/anthropics/anthropic-sdk-go/v2#BetaManagedAgentsBedrockUserMessageEvent">BetaManagedAgentsBedrockUserMessageEvent</a>
- <a href="https://pkg.go.dev/github.com/anthropics/anthropic-sdk-go/v2">anthropic</a>.<a href="https://pkg.go.dev/github.com/anthropics/anthropic-sdk-go/v2#BetaManagedAgentsBedrockUserToolConfirmationEvent">BetaManagedAgentsBedrockUserToolConfirmationEvent</a>
- <a href="https://pkg.go.dev/github.com/anthropics/anthropic-sdk-go/v2">anthropic</a>.<a href="https://pkg.go.dev/github.com/anthropics/anthropic-sdk-go/v2#BetaManagedAgentsMountPathConflictErrorObject">BetaManagedAgentsMountPathConflictErrorObject</a>
- <a href="https://pkg.go.dev/github.com/anthropics/anthropic-sdk-go/v2">anthropic</a>.<a href="https://pkg.go.dev/github.com/anthropics/anthropic-sdk-go/v2#BetaManagedAgentsS3AccessDeniedErrorObject">BetaManagedAgentsS3AccessDeniedErrorObject</a>
- <a href="https://pkg.go.dev/github.com/anthropics/anthropic-sdk-go/v2">anthropic</a>.<a href="https://pkg.go.dev/github.com/anthropics/anthropic-sdk-go/v2#BetaManagedAgentsS3CopyErrorObject">BetaManagedAgentsS3CopyErrorObject</a>
- <a href="https://pkg.go.dev/github.com/anthropics/anthropic-sdk-go/v2">anthropic</a>.<a href="https://pkg.go.dev/github.com/anthropics/anthropic-sdk-go/v2#BetaManagedAgentsS3MountErrorObject">BetaManagedAgentsS3MountErrorObject</a>
- <a href="https://pkg.go.dev/github.com/anthropics/anthropic-sdk-go/v2">anthropic</a>.<a href="https://pkg.go.dev/github.com/anthropics/anthropic-sdk-go/v2#BetaManagedAgentsS3NotFoundErrorObject">BetaManagedAgentsS3NotFoundErrorObject</a>
- <a href="https://pkg.go.dev/github.com/anthropics/anthropic-sdk-go/v2">anthropic</a>.<a href="https://pkg.go.dev/github.com/anthropics/anthropic-sdk-go/v2#BetaManagedAgentsSendBedrockSessionEvents">BetaManagedAgentsSendBedrockSessionEvents</a>
- <a href="https://pkg.go.dev/github.com/anthropics/anthropic-sdk-go/v2">anthropic</a>.<a href="https://pkg.go.dev/github.com/anthropics/anthropic-sdk-go/v2#BetaManagedAgentsStreamBedrockSessionEventsUnion">BetaManagedAgentsStreamBedrockSessionEventsUnion</a>
- <a href="https://pkg.go.dev/github.com/anthropics/anthropic-sdk-go/v2">anthropic</a>.<a href="https://pkg.go.dev/github.com/anthropics/anthropic-sdk-go/v2#BetaManagedAgentsWorkingDirectoryErrorObject">BetaManagedAgentsWorkingDirectoryErrorObject</a>

Methods:

- <code title="get /v1/sessions/{session_id}/events">client.Beta.Bedrock.Sessions.Events.<a href="https://pkg.go.dev/github.com/anthropics/anthropic-sdk-go/v2#BetaBedrockSessionEventService.List">List</a>(ctx <a href="https://pkg.go.dev/context">context</a>.<a href="https://pkg.go.dev/context#Context">Context</a>, sessionID <a href="https://pkg.go.dev/builtin#string">string</a>, params <a href="https://pkg.go.dev/github.com/anthropics/anthropic-sdk-go/v2">anthropic</a>.<a href="https://pkg.go.dev/github.com/anthropics/anthropic-sdk-go/v2#BetaBedrockSessionEventListParams">BetaBedrockSessionEventListParams</a>) (\*<a href="https://pkg.go.dev/github.com/anthropics/anthropic-sdk-go/v2/packages/pagination">pagination</a>.<a href="https://pkg.go.dev/github.com/anthropics/anthropic-sdk-go/v2/packages/pagination#PageCursor">PageCursor</a>[<a href="https://pkg.go.dev/github.com/anthropics/anthropic-sdk-go/v2">anthropic</a>.<a href="https://pkg.go.dev/github.com/anthropics/anthropic-sdk-go/v2#BetaManagedAgentsBedrockSessionEventUnion">BetaManagedAgentsBedrockSessionEventUnion</a>], <a href="https://pkg.go.dev/builtin#error">error</a>)</code>
- <code title="post /v1/sessions/{session_id}/events">client.Beta.Bedrock.Sessions.Events.<a href="https://pkg.go.dev/github.com/anthropics/anthropic-sdk-go/v2#BetaBedrockSessionEventService.Send">Send</a>(ctx <a href="https://pkg.go.dev/context">context</a>.<a href="https://pkg.go.dev/context#Context">Context</a>, sessionID <a href="https://pkg.go.dev/builtin#string">string</a>, params <a href="https://pkg.go.dev/github.com/anthropics/anthropic-sdk-go/v2">anthropic</a>.<a href="https://pkg.go.dev/github.com/anthropics/anthropic-sdk-go/v2#BetaBedrockSessionEventSendParams">BetaBedrockSessionEventSendParams</a>) (\*<a href="https://pkg.go.dev/github.com/anthropics/anthropic-sdk-go/v2">anthropic</a>.<a href="https://pkg.go.dev/github.com/anthropics/anthropic-sdk-go/v2#BetaManagedAgentsSendBedrockSessionEvents">BetaManagedAgentsSendBedrockSessionEvents</a>, <a href="https://pkg.go.dev/builtin#error">error</a>)</code>
- <code title="get /v1/sessions/{session_id}/events/stream">client.Beta.Bedrock.Sessions.Events.<a href="https://pkg.go.dev/github.com/anthropics/anthropic-sdk-go/v2#BetaBedrockSessionEventService.StreamEvents">StreamEvents</a>(ctx <a href="https://pkg.go.dev/context">context</a>.<a href="https://pkg.go.dev/context#Context">Context</a>, sessionID <a href="https://pkg.go.dev/builtin#string">string</a>, params <a href="https://pkg.go.dev/github.com/anthropics/anthropic-sdk-go/v2">anthropic</a>.<a href="https://pkg.go.dev/github.com/anthropics/anthropic-sdk-go/v2#BetaBedrockSessionEventStreamParams">BetaBedrockSessionEventStreamParams</a>) \*<a href="https://pkg.go.dev/github.com/anthropics/anthropic-sdk-go/v2/packages/ssestream">ssestream</a>.<a href="https://pkg.go.dev/github.com/anthropics/anthropic-sdk-go/v2/packages/ssestream#Stream">Stream</a>[<a href="https://pkg.go.dev/github.com/anthropics/anthropic-sdk-go/v2">anthropic</a>.<a href="https://pkg.go.dev/github.com/anthropics/anthropic-sdk-go/v2#BetaManagedAgentsStreamBedrockSessionEventsUnion">BetaManagedAgentsStreamBedrockSessionEventsUnion</a>]</code>

#### Threads

Response Types:

- <a href="https://pkg.go.dev/github.com/anthropics/anthropic-sdk-go/v2">anthropic</a>.<a href="https://pkg.go.dev/github.com/anthropics/anthropic-sdk-go/v2#BetaManagedAgentsBedrockSessionThread">BetaManagedAgentsBedrockSessionThread</a>
- <a href="https://pkg.go.dev/github.com/anthropics/anthropic-sdk-go/v2">anthropic</a>.<a href="https://pkg.go.dev/github.com/anthropics/anthropic-sdk-go/v2#BetaManagedAgentsBedrockSessionThreadAgentEntryUnion">BetaManagedAgentsBedrockSessionThreadAgentEntryUnion</a>
- <a href="https://pkg.go.dev/github.com/anthropics/anthropic-sdk-go/v2">anthropic</a>.<a href="https://pkg.go.dev/github.com/anthropics/anthropic-sdk-go/v2#BetaManagedAgentsStreamBedrockSessionThreadEventsUnion">BetaManagedAgentsStreamBedrockSessionThreadEventsUnion</a>

Methods:

- <code title="get /v1/sessions/{session_id}/threads/{thread_id}">client.Beta.Bedrock.Sessions.Threads.<a href="https://pkg.go.dev/github.com/anthropics/anthropic-sdk-go/v2#BetaBedrockSessionThreadService.Get">Get</a>(ctx <a href="https://pkg.go.dev/context">context</a>.<a href="https://pkg.go.dev/context#Context">Context</a>, threadID <a href="https://pkg.go.dev/builtin#string">string</a>, params <a href="https://pkg.go.dev/github.com/anthropics/anthropic-sdk-go/v2">anthropic</a>.<a href="https://pkg.go.dev/github.com/anthropics/anthropic-sdk-go/v2#BetaBedrockSessionThreadGetParams">BetaBedrockSessionThreadGetParams</a>) (\*<a href="https://pkg.go.dev/github.com/anthropics/anthropic-sdk-go/v2">anthropic</a>.<a href="https://pkg.go.dev/github.com/anthropics/anthropic-sdk-go/v2#BetaManagedAgentsBedrockSessionThread">BetaManagedAgentsBedrockSessionThread</a>, <a href="https://pkg.go.dev/builtin#error">error</a>)</code>
- <code title="get /v1/sessions/{session_id}/threads">client.Beta.Bedrock.Sessions.Threads.<a href="https://pkg.go.dev/github.com/anthropics/anthropic-sdk-go/v2#BetaBedrockSessionThreadService.List">List</a>(ctx <a href="https://pkg.go.dev/context">context</a>.<a href="https://pkg.go.dev/context#Context">Context</a>, sessionID <a href="https://pkg.go.dev/builtin#string">string</a>, params <a href="https://pkg.go.dev/github.com/anthropics/anthropic-sdk-go/v2">anthropic</a>.<a href="https://pkg.go.dev/github.com/anthropics/anthropic-sdk-go/v2#BetaBedrockSessionThreadListParams">BetaBedrockSessionThreadListParams</a>) (\*<a href="https://pkg.go.dev/github.com/anthropics/anthropic-sdk-go/v2/packages/pagination">pagination</a>.<a href="https://pkg.go.dev/github.com/anthropics/anthropic-sdk-go/v2/packages/pagination#PageCursor">PageCursor</a>[<a href="https://pkg.go.dev/github.com/anthropics/anthropic-sdk-go/v2">anthropic</a>.<a href="https://pkg.go.dev/github.com/anthropics/anthropic-sdk-go/v2#BetaManagedAgentsBedrockSessionThread">BetaManagedAgentsBedrockSessionThread</a>], <a href="https://pkg.go.dev/builtin#error">error</a>)</code>
- <code title="post /v1/sessions/{session_id}/threads/{thread_id}/archive">client.Beta.Bedrock.Sessions.Threads.<a href="https://pkg.go.dev/github.com/anthropics/anthropic-sdk-go/v2#BetaBedrockSessionThreadService.Archive">Archive</a>(ctx <a href="https://pkg.go.dev/context">context</a>.<a href="https://pkg.go.dev/context#Context">Context</a>, threadID <a href="https://pkg.go.dev/builtin#string">string</a>, params <a href="https://pkg.go.dev/github.com/anthropics/anthropic-sdk-go/v2">anthropic</a>.<a href="https://pkg.go.dev/github.com/anthropics/anthropic-sdk-go/v2#BetaBedrockSessionThreadArchiveParams">BetaBedrockSessionThreadArchiveParams</a>) (\*<a href="https://pkg.go.dev/github.com/anthropics/anthropic-sdk-go/v2">anthropic</a>.<a href="https://pkg.go.dev/github.com/anthropics/anthropic-sdk-go/v2#BetaManagedAgentsBedrockSessionThread">BetaManagedAgentsBedrockSessionThread</a>, <a href="https://pkg.go.dev/builtin#error">error</a>)</code>

##### Events

Methods:

- <code title="get /v1/sessions/{session_id}/threads/{thread_id}/events">client.Beta.Bedrock.Sessions.Threads.Events.<a href="https://pkg.go.dev/github.com/anthropics/anthropic-sdk-go/v2#BetaBedrockSessionThreadEventService.List">List</a>(ctx <a href="https://pkg.go.dev/context">context</a>.<a href="https://pkg.go.dev/context#Context">Context</a>, threadID <a href="https://pkg.go.dev/builtin#string">string</a>, params <a href="https://pkg.go.dev/github.com/anthropics/anthropic-sdk-go/v2">anthropic</a>.<a href="https://pkg.go.dev/github.com/anthropics/anthropic-sdk-go/v2#BetaBedrockSessionThreadEventListParams">BetaBedrockSessionThreadEventListParams</a>) (\*<a href="https://pkg.go.dev/github.com/anthropics/anthropic-sdk-go/v2/packages/pagination">pagination</a>.<a href="https://pkg.go.dev/github.com/anthropics/anthropic-sdk-go/v2/packages/pagination#PageCursor">PageCursor</a>[<a href="https://pkg.go.dev/github.com/anthropics/anthropic-sdk-go/v2">anthropic</a>.<a href="https://pkg.go.dev/github.com/anthropics/anthropic-sdk-go/v2#BetaManagedAgentsBedrockSessionEventUnion">BetaManagedAgentsBedrockSessionEventUnion</a>], <a href="https://pkg.go.dev/builtin#error">error</a>)</code>
- <code title="get /v1/sessions/{session_id}/threads/{thread_id}/stream">client.Beta.Bedrock.Sessions.Threads.Events.<a href="https://pkg.go.dev/github.com/anthropics/anthropic-sdk-go/v2#BetaBedrockSessionThreadEventService.StreamEvents">StreamEvents</a>(ctx <a href="https://pkg.go.dev/context">context</a>.<a href="https://pkg.go.dev/context#Context">Context</a>, threadID <a href="https://pkg.go.dev/builtin#string">string</a>, params <a href="https://pkg.go.dev/github.com/anthropics/anthropic-sdk-go/v2">anthropic</a>.<a href="https://pkg.go.dev/github.com/anthropics/anthropic-sdk-go/v2#BetaBedrockSessionThreadEventStreamParams">BetaBedrockSessionThreadEventStreamParams</a>) \*<a href="https://pkg.go.dev/github.com/anthropics/anthropic-sdk-go/v2/packages/ssestream">ssestream</a>.<a href="https://pkg.go.dev/github.com/anthropics/anthropic-sdk-go/v2/packages/ssestream#Stream">Stream</a>[<a href="https://pkg.go.dev/github.com/anthropics/anthropic-sdk-go/v2">anthropic</a>.<a href="https://pkg.go.dev/github.com/anthropics/anthropic-sdk-go/v2#BetaManagedAgentsStreamBedrockSessionThreadEventsUnion">BetaManagedAgentsStreamBedrockSessionThreadEventsUnion</a>]</code>

### MemoryStores

Params Types:

- <a href="https://pkg.go.dev/github.com/anthropics/anthropic-sdk-go/v2">anthropic</a>.<a href="https://pkg.go.dev/github.com/anthropics/anthropic-sdk-go/v2#BetaManagedAgentsManagedMemoryStoreBackendParam">BetaManagedAgentsManagedMemoryStoreBackendParam</a>
- <a href="https://pkg.go.dev/github.com/anthropics/anthropic-sdk-go/v2">anthropic</a>.<a href="https://pkg.go.dev/github.com/anthropics/anthropic-sdk-go/v2#BetaManagedAgentsMemoryStoreBackendUnionParam">BetaManagedAgentsMemoryStoreBackendUnionParam</a>

Response Types:

- <a href="https://pkg.go.dev/github.com/anthropics/anthropic-sdk-go/v2">anthropic</a>.<a href="https://pkg.go.dev/github.com/anthropics/anthropic-sdk-go/v2#BetaManagedAgentsBedrockMemoryStore">BetaManagedAgentsBedrockMemoryStore</a>
- <a href="https://pkg.go.dev/github.com/anthropics/anthropic-sdk-go/v2">anthropic</a>.<a href="https://pkg.go.dev/github.com/anthropics/anthropic-sdk-go/v2#BetaManagedAgentsBedrockMemoryStoreListItem">BetaManagedAgentsBedrockMemoryStoreListItem</a>
- <a href="https://pkg.go.dev/github.com/anthropics/anthropic-sdk-go/v2">anthropic</a>.<a href="https://pkg.go.dev/github.com/anthropics/anthropic-sdk-go/v2#BetaManagedAgentsManagedMemoryStoreBackend">BetaManagedAgentsManagedMemoryStoreBackend</a>
- <a href="https://pkg.go.dev/github.com/anthropics/anthropic-sdk-go/v2">anthropic</a>.<a href="https://pkg.go.dev/github.com/anthropics/anthropic-sdk-go/v2#BetaManagedAgentsMemoryStoreBackendUnion">BetaManagedAgentsMemoryStoreBackendUnion</a>

Methods:

- <code title="post /v1/memory_stores">client.Beta.Bedrock.MemoryStores.<a href="https://pkg.go.dev/github.com/anthropics/anthropic-sdk-go/v2#BetaBedrockMemoryStoreService.New">New</a>(ctx <a href="https://pkg.go.dev/context">context</a>.<a href="https://pkg.go.dev/context#Context">Context</a>, params <a href="https://pkg.go.dev/github.com/anthropics/anthropic-sdk-go/v2">anthropic</a>.<a href="https://pkg.go.dev/github.com/anthropics/anthropic-sdk-go/v2#BetaBedrockMemoryStoreNewParams">BetaBedrockMemoryStoreNewParams</a>) (\*<a href="https://pkg.go.dev/github.com/anthropics/anthropic-sdk-go/v2">anthropic</a>.<a href="https://pkg.go.dev/github.com/anthropics/anthropic-sdk-go/v2#BetaManagedAgentsBedrockMemoryStore">BetaManagedAgentsBedrockMemoryStore</a>, <a href="https://pkg.go.dev/builtin#error">error</a>)</code>
- <code title="get /v1/memory_stores/{memory_store_id}">client.Beta.Bedrock.MemoryStores.<a href="https://pkg.go.dev/github.com/anthropics/anthropic-sdk-go/v2#BetaBedrockMemoryStoreService.Get">Get</a>(ctx <a href="https://pkg.go.dev/context">context</a>.<a href="https://pkg.go.dev/context#Context">Context</a>, memoryStoreID <a href="https://pkg.go.dev/builtin#string">string</a>, query <a href="https://pkg.go.dev/github.com/anthropics/anthropic-sdk-go/v2">anthropic</a>.<a href="https://pkg.go.dev/github.com/anthropics/anthropic-sdk-go/v2#BetaBedrockMemoryStoreGetParams">BetaBedrockMemoryStoreGetParams</a>) (\*<a href="https://pkg.go.dev/github.com/anthropics/anthropic-sdk-go/v2">anthropic</a>.<a href="https://pkg.go.dev/github.com/anthropics/anthropic-sdk-go/v2#BetaManagedAgentsBedrockMemoryStore">BetaManagedAgentsBedrockMemoryStore</a>, <a href="https://pkg.go.dev/builtin#error">error</a>)</code>
- <code title="post /v1/memory_stores/{memory_store_id}">client.Beta.Bedrock.MemoryStores.<a href="https://pkg.go.dev/github.com/anthropics/anthropic-sdk-go/v2#BetaBedrockMemoryStoreService.Update">Update</a>(ctx <a href="https://pkg.go.dev/context">context</a>.<a href="https://pkg.go.dev/context#Context">Context</a>, memoryStoreID <a href="https://pkg.go.dev/builtin#string">string</a>, params <a href="https://pkg.go.dev/github.com/anthropics/anthropic-sdk-go/v2">anthropic</a>.<a href="https://pkg.go.dev/github.com/anthropics/anthropic-sdk-go/v2#BetaBedrockMemoryStoreUpdateParams">BetaBedrockMemoryStoreUpdateParams</a>) (\*<a href="https://pkg.go.dev/github.com/anthropics/anthropic-sdk-go/v2">anthropic</a>.<a href="https://pkg.go.dev/github.com/anthropics/anthropic-sdk-go/v2#BetaManagedAgentsBedrockMemoryStore">BetaManagedAgentsBedrockMemoryStore</a>, <a href="https://pkg.go.dev/builtin#error">error</a>)</code>
- <code title="get /v1/memory_stores">client.Beta.Bedrock.MemoryStores.<a href="https://pkg.go.dev/github.com/anthropics/anthropic-sdk-go/v2#BetaBedrockMemoryStoreService.List">List</a>(ctx <a href="https://pkg.go.dev/context">context</a>.<a href="https://pkg.go.dev/context#Context">Context</a>, params <a href="https://pkg.go.dev/github.com/anthropics/anthropic-sdk-go/v2">anthropic</a>.<a href="https://pkg.go.dev/github.com/anthropics/anthropic-sdk-go/v2#BetaBedrockMemoryStoreListParams">BetaBedrockMemoryStoreListParams</a>) (\*<a href="https://pkg.go.dev/github.com/anthropics/anthropic-sdk-go/v2/packages/pagination">pagination</a>.<a href="https://pkg.go.dev/github.com/anthropics/anthropic-sdk-go/v2/packages/pagination#PageCursor">PageCursor</a>[<a href="https://pkg.go.dev/github.com/anthropics/anthropic-sdk-go/v2">anthropic</a>.<a href="https://pkg.go.dev/github.com/anthropics/anthropic-sdk-go/v2#BetaManagedAgentsBedrockMemoryStoreListItem">BetaManagedAgentsBedrockMemoryStoreListItem</a>], <a href="https://pkg.go.dev/builtin#error">error</a>)</code>
- <code title="delete /v1/memory_stores/{memory_store_id}">client.Beta.Bedrock.MemoryStores.<a href="https://pkg.go.dev/github.com/anthropics/anthropic-sdk-go/v2#BetaBedrockMemoryStoreService.Delete">Delete</a>(ctx <a href="https://pkg.go.dev/context">context</a>.<a href="https://pkg.go.dev/context#Context">Context</a>, memoryStoreID <a href="https://pkg.go.dev/builtin#string">string</a>, body <a href="https://pkg.go.dev/github.com/anthropics/anthropic-sdk-go/v2">anthropic</a>.<a href="https://pkg.go.dev/github.com/anthropics/anthropic-sdk-go/v2#BetaBedrockMemoryStoreDeleteParams">BetaBedrockMemoryStoreDeleteParams</a>) (\*<a href="https://pkg.go.dev/github.com/anthropics/anthropic-sdk-go/v2">anthropic</a>.<a href="https://pkg.go.dev/github.com/anthropics/anthropic-sdk-go/v2#BetaManagedAgentsDeletedMemoryStore">BetaManagedAgentsDeletedMemoryStore</a>, <a href="https://pkg.go.dev/builtin#error">error</a>)</code>
- <code title="post /v1/memory_stores/{memory_store_id}/archive">client.Beta.Bedrock.MemoryStores.<a href="https://pkg.go.dev/github.com/anthropics/anthropic-sdk-go/v2#BetaBedrockMemoryStoreService.Archive">Archive</a>(ctx <a href="https://pkg.go.dev/context">context</a>.<a href="https://pkg.go.dev/context#Context">Context</a>, memoryStoreID <a href="https://pkg.go.dev/builtin#string">string</a>, body <a href="https://pkg.go.dev/github.com/anthropics/anthropic-sdk-go/v2">anthropic</a>.<a href="https://pkg.go.dev/github.com/anthropics/anthropic-sdk-go/v2#BetaBedrockMemoryStoreArchiveParams">BetaBedrockMemoryStoreArchiveParams</a>) (\*<a href="https://pkg.go.dev/github.com/anthropics/anthropic-sdk-go/v2">anthropic</a>.<a href="https://pkg.go.dev/github.com/anthropics/anthropic-sdk-go/v2#BetaManagedAgentsBedrockMemoryStore">BetaManagedAgentsBedrockMemoryStore</a>, <a href="https://pkg.go.dev/builtin#error">error</a>)</code>

#### Memories

Methods:

- <code title="post /v1/memory_stores/{memory_store_id}/memories">client.Beta.Bedrock.MemoryStores.Memories.<a href="https://pkg.go.dev/github.com/anthropics/anthropic-sdk-go/v2#BetaBedrockMemoryStoreMemoryService.New">New</a>(ctx <a href="https://pkg.go.dev/context">context</a>.<a href="https://pkg.go.dev/context#Context">Context</a>, memoryStoreID <a href="https://pkg.go.dev/builtin#string">string</a>, params <a href="https://pkg.go.dev/github.com/anthropics/anthropic-sdk-go/v2">anthropic</a>.<a href="https://pkg.go.dev/github.com/anthropics/anthropic-sdk-go/v2#BetaBedrockMemoryStoreMemoryNewParams">BetaBedrockMemoryStoreMemoryNewParams</a>) (\*<a href="https://pkg.go.dev/github.com/anthropics/anthropic-sdk-go/v2">anthropic</a>.<a href="https://pkg.go.dev/github.com/anthropics/anthropic-sdk-go/v2#BetaManagedAgentsMemory">BetaManagedAgentsMemory</a>, <a href="https://pkg.go.dev/builtin#error">error</a>)</code>
- <code title="get /v1/memory_stores/{memory_store_id}/memories/{memory_id}">client.Beta.Bedrock.MemoryStores.Memories.<a href="https://pkg.go.dev/github.com/anthropics/anthropic-sdk-go/v2#BetaBedrockMemoryStoreMemoryService.Get">Get</a>(ctx <a href="https://pkg.go.dev/context">context</a>.<a href="https://pkg.go.dev/context#Context">Context</a>, memoryID <a href="https://pkg.go.dev/builtin#string">string</a>, params <a href="https://pkg.go.dev/github.com/anthropics/anthropic-sdk-go/v2">anthropic</a>.<a href="https://pkg.go.dev/github.com/anthropics/anthropic-sdk-go/v2#BetaBedrockMemoryStoreMemoryGetParams">BetaBedrockMemoryStoreMemoryGetParams</a>) (\*<a href="https://pkg.go.dev/github.com/anthropics/anthropic-sdk-go/v2">anthropic</a>.<a href="https://pkg.go.dev/github.com/anthropics/anthropic-sdk-go/v2#BetaManagedAgentsMemory">BetaManagedAgentsMemory</a>, <a href="https://pkg.go.dev/builtin#error">error</a>)</code>
- <code title="post /v1/memory_stores/{memory_store_id}/memories/{memory_id}">client.Beta.Bedrock.MemoryStores.Memories.<a href="https://pkg.go.dev/github.com/anthropics/anthropic-sdk-go/v2#BetaBedrockMemoryStoreMemoryService.Update">Update</a>(ctx <a href="https://pkg.go.dev/context">context</a>.<a href="https://pkg.go.dev/context#Context">Context</a>, memoryID <a href="https://pkg.go.dev/builtin#string">string</a>, params <a href="https://pkg.go.dev/github.com/anthropics/anthropic-sdk-go/v2">anthropic</a>.<a href="https://pkg.go.dev/github.com/anthropics/anthropic-sdk-go/v2#BetaBedrockMemoryStoreMemoryUpdateParams">BetaBedrockMemoryStoreMemoryUpdateParams</a>) (\*<a href="https://pkg.go.dev/github.com/anthropics/anthropic-sdk-go/v2">anthropic</a>.<a href="https://pkg.go.dev/github.com/anthropics/anthropic-sdk-go/v2#BetaManagedAgentsMemory">BetaManagedAgentsMemory</a>, <a href="https://pkg.go.dev/builtin#error">error</a>)</code>
- <code title="get /v1/memory_stores/{memory_store_id}/memories">client.Beta.Bedrock.MemoryStores.Memories.<a href="https://pkg.go.dev/github.com/anthropics/anthropic-sdk-go/v2#BetaBedrockMemoryStoreMemoryService.List">List</a>(ctx <a href="https://pkg.go.dev/context">context</a>.<a href="https://pkg.go.dev/context#Context">Context</a>, memoryStoreID <a href="https://pkg.go.dev/builtin#string">string</a>, params <a href="https://pkg.go.dev/github.com/anthropics/anthropic-sdk-go/v2">anthropic</a>.<a href="https://pkg.go.dev/github.com/anthropics/anthropic-sdk-go/v2#BetaBedrockMemoryStoreMemoryListParams">BetaBedrockMemoryStoreMemoryListParams</a>) (\*<a href="https://pkg.go.dev/github.com/anthropics/anthropic-sdk-go/v2/packages/pagination">pagination</a>.<a href="https://pkg.go.dev/github.com/anthropics/anthropic-sdk-go/v2/packages/pagination#PageCursor">PageCursor</a>[<a href="https://pkg.go.dev/github.com/anthropics/anthropic-sdk-go/v2">anthropic</a>.<a href="https://pkg.go.dev/github.com/anthropics/anthropic-sdk-go/v2#BetaManagedAgentsMemoryListItemUnion">BetaManagedAgentsMemoryListItemUnion</a>], <a href="https://pkg.go.dev/builtin#error">error</a>)</code>
- <code title="delete /v1/memory_stores/{memory_store_id}/memories/{memory_id}">client.Beta.Bedrock.MemoryStores.Memories.<a href="https://pkg.go.dev/github.com/anthropics/anthropic-sdk-go/v2#BetaBedrockMemoryStoreMemoryService.Delete">Delete</a>(ctx <a href="https://pkg.go.dev/context">context</a>.<a href="https://pkg.go.dev/context#Context">Context</a>, memoryID <a href="https://pkg.go.dev/builtin#string">string</a>, params <a href="https://pkg.go.dev/github.com/anthropics/anthropic-sdk-go/v2">anthropic</a>.<a href="https://pkg.go.dev/github.com/anthropics/anthropic-sdk-go/v2#BetaBedrockMemoryStoreMemoryDeleteParams">BetaBedrockMemoryStoreMemoryDeleteParams</a>) (\*<a href="https://pkg.go.dev/github.com/anthropics/anthropic-sdk-go/v2">anthropic</a>.<a href="https://pkg.go.dev/github.com/anthropics/anthropic-sdk-go/v2#BetaManagedAgentsDeletedMemory">BetaManagedAgentsDeletedMemory</a>, <a href="https://pkg.go.dev/builtin#error">error</a>)</code>

#### MemoryVersions

Response Types:

- <a href="https://pkg.go.dev/github.com/anthropics/anthropic-sdk-go/v2">anthropic</a>.<a href="https://pkg.go.dev/github.com/anthropics/anthropic-sdk-go/v2#BetaManagedAgentsBedrockMemoryActorUnion">BetaManagedAgentsBedrockMemoryActorUnion</a>
- <a href="https://pkg.go.dev/github.com/anthropics/anthropic-sdk-go/v2">anthropic</a>.<a href="https://pkg.go.dev/github.com/anthropics/anthropic-sdk-go/v2#BetaManagedAgentsBedrockMemoryVersion">BetaManagedAgentsBedrockMemoryVersion</a>
- <a href="https://pkg.go.dev/github.com/anthropics/anthropic-sdk-go/v2">anthropic</a>.<a href="https://pkg.go.dev/github.com/anthropics/anthropic-sdk-go/v2#BetaManagedAgentsBedrockSessionActor">BetaManagedAgentsBedrockSessionActor</a>

Methods:

- <code title="get /v1/memory_stores/{memory_store_id}/memory_versions/{memory_version_id}">client.Beta.Bedrock.MemoryStores.MemoryVersions.<a href="https://pkg.go.dev/github.com/anthropics/anthropic-sdk-go/v2#BetaBedrockMemoryStoreMemoryVersionService.Get">Get</a>(ctx <a href="https://pkg.go.dev/context">context</a>.<a href="https://pkg.go.dev/context#Context">Context</a>, memoryVersionID <a href="https://pkg.go.dev/builtin#string">string</a>, params <a href="https://pkg.go.dev/github.com/anthropics/anthropic-sdk-go/v2">anthropic</a>.<a href="https://pkg.go.dev/github.com/anthropics/anthropic-sdk-go/v2#BetaBedrockMemoryStoreMemoryVersionGetParams">BetaBedrockMemoryStoreMemoryVersionGetParams</a>) (\*<a href="https://pkg.go.dev/github.com/anthropics/anthropic-sdk-go/v2">anthropic</a>.<a href="https://pkg.go.dev/github.com/anthropics/anthropic-sdk-go/v2#BetaManagedAgentsBedrockMemoryVersion">BetaManagedAgentsBedrockMemoryVersion</a>, <a href="https://pkg.go.dev/builtin#error">error</a>)</code>
- <code title="get /v1/memory_stores/{memory_store_id}/memory_versions">client.Beta.Bedrock.MemoryStores.MemoryVersions.<a href="https://pkg.go.dev/github.com/anthropics/anthropic-sdk-go/v2#BetaBedrockMemoryStoreMemoryVersionService.List">List</a>(ctx <a href="https://pkg.go.dev/context">context</a>.<a href="https://pkg.go.dev/context#Context">Context</a>, memoryStoreID <a href="https://pkg.go.dev/builtin#string">string</a>, params <a href="https://pkg.go.dev/github.com/anthropics/anthropic-sdk-go/v2">anthropic</a>.<a href="https://pkg.go.dev/github.com/anthropics/anthropic-sdk-go/v2#BetaBedrockMemoryStoreMemoryVersionListParams">BetaBedrockMemoryStoreMemoryVersionListParams</a>) (\*<a href="https://pkg.go.dev/github.com/anthropics/anthropic-sdk-go/v2/packages/pagination">pagination</a>.<a href="https://pkg.go.dev/github.com/anthropics/anthropic-sdk-go/v2/packages/pagination#PageCursor">PageCursor</a>[<a href="https://pkg.go.dev/github.com/anthropics/anthropic-sdk-go/v2">anthropic</a>.<a href="https://pkg.go.dev/github.com/anthropics/anthropic-sdk-go/v2#BetaManagedAgentsBedrockMemoryVersion">BetaManagedAgentsBedrockMemoryVersion</a>], <a href="https://pkg.go.dev/builtin#error">error</a>)</code>
- <code title="post /v1/memory_stores/{memory_store_id}/memory_versions/{memory_version_id}/redact">client.Beta.Bedrock.MemoryStores.MemoryVersions.<a href="https://pkg.go.dev/github.com/anthropics/anthropic-sdk-go/v2#BetaBedrockMemoryStoreMemoryVersionService.Redact">Redact</a>(ctx <a href="https://pkg.go.dev/context">context</a>.<a href="https://pkg.go.dev/context#Context">Context</a>, memoryVersionID <a href="https://pkg.go.dev/builtin#string">string</a>, params <a href="https://pkg.go.dev/github.com/anthropics/anthropic-sdk-go/v2">anthropic</a>.<a href="https://pkg.go.dev/github.com/anthropics/anthropic-sdk-go/v2#BetaBedrockMemoryStoreMemoryVersionRedactParams">BetaBedrockMemoryStoreMemoryVersionRedactParams</a>) (\*<a href="https://pkg.go.dev/github.com/anthropics/anthropic-sdk-go/v2">anthropic</a>.<a href="https://pkg.go.dev/github.com/anthropics/anthropic-sdk-go/v2#BetaManagedAgentsBedrockMemoryVersion">BetaManagedAgentsBedrockMemoryVersion</a>, <a href="https://pkg.go.dev/builtin#error">error</a>)</code>
