# Tool Helpers

The SDK provides helper functions for defining tools and automatically running the conversation loop between Claude and your tools until Claude produces a final response.

## Defining Tools

Use the `toolrunner` package to create a `BetaTool` that combines the tool definition with its execution handler. There are three ways to create tools:

- `NewBetaToolFromJSONSchema` - Automatically generates schema from a struct with `jsonschema` tags (recommended)
- `NewBetaToolFromBytes` - Creates a tool from JSON schema bytes
- `NewBetaTool` - Creates a tool from an explicit `BetaToolInputSchemaParam`

The generic type parameter is automatically inferred from your handler function's signature, so you don't need to specify it explicitly.

### Automatic Schema Generation from Structs (Recommended)

The easiest approach is to use `NewBetaToolFromJSONSchema`, which automatically generates the schema from your struct using `jsonschema` tags:

```go
type GetWeatherInput struct {
	City  string `json:"city" jsonschema:"required,description=The city name"`
	Units string `json:"units,omitempty" jsonschema:"enum=celsius,enum=fahrenheit,description=Temperature units"`
}

weatherTool, err := toolrunner.NewBetaToolFromJSONSchema(
	"get_weather",
	"Get current weather for a city",
	func(ctx context.Context, input GetWeatherInput) (anthropic.BetaToolResultBlockParamContentUnion, error) {
		return anthropic.BetaToolResultBlockParamContentUnion{
			OfText: &anthropic.BetaTextBlockParam{
				Text: fmt.Sprintf("Weather in %s: 72°F, sunny", input.City),
			},
		}, nil
	},
)
```

### Using JSON Bytes

You can provide the schema as JSON bytes using `NewBetaToolFromBytes`:

```go
type GetWeatherInput struct {
	City string `json:"city"`
}

weatherTool, err := toolrunner.NewBetaToolFromBytes(
	"get_weather",
	"Get current weather for a city",
	[]byte(`{
		"type": "object",
		"properties": {
			"city": {"type": "string", "description": "The city name"}
		},
		"required": ["city"]
	}`),
	func(ctx context.Context, input GetWeatherInput) (anthropic.BetaToolResultBlockParamContentUnion, error) {
		// Your handler here
	},
)
```

### Using an Explicit Schema

For full control, use `NewBetaTool` with a `BetaToolInputSchemaParam` directly:

```go
weatherTool := toolrunner.NewBetaTool(
	"get_weather",
	"Get current weather for a city",
	anthropic.BetaToolInputSchemaParam{
		Properties: map[string]any{
			"city": map[string]any{
				"type":        "string",
				"description": "The city name",
			},
		},
	},
	handler,
)
```

### Raw JSON Input

If you prefer to handle JSON parsing yourself, use `json.RawMessage` or `[]byte` as the input type:

```go
rawTool, err := toolrunner.NewBetaToolFromBytes(
	"process_data",
	"Process raw JSON data",
	schemaBytes,
	func(ctx context.Context, input json.RawMessage) (anthropic.BetaToolResultBlockParamContentUnion, error) {
		// Parse the JSON yourself
		var data map[string]any
		json.Unmarshal(input, &data)
		// ...
	},
)
```

## Tool Runner

The `BetaToolRunner` automatically handles the conversation loop between Claude and your tools. On each iteration, it:

1. Sends the current messages to Claude
2. If the message's `StopReason` is `tool_use`, executes the requested tools in parallel and adds the results to the conversation
3. If it is `pause_turn` or `compaction`, sends the turn back unchanged so the server can resume it
4. Repeats until Claude stops for any other reason (e.g. `end_turn`, `max_tokens`), returning that final message without running tools

### Basic Usage

```go
tools := []anthropic.BetaTool{weatherTool}

runner := client.Beta.Messages.NewToolRunner(tools, anthropic.BetaToolRunnerParams{
	BetaMessageNewParams: anthropic.BetaMessageNewParams{
		Model:     anthropic.ModelClaudeSonnet5_6,
		MaxTokens: 1024,
		Messages: []anthropic.BetaMessageParam{
			anthropic.NewBetaUserMessage(anthropic.NewBetaTextBlock("What's the weather in Tokyo?")),
		},
	},
})

// Run the entire conversation to completion
message, err := runner.RunToCompletion(context.Background())
```

### Iterating Over Messages

Use `All()` to iterate over each message in the conversation:

```go
for message, err := range runner.All(ctx) {
	if err != nil {
		log.Fatal(err)
	}
	for _, block := range message.Content {
		switch b := block.AsAny().(type) {
		case anthropic.BetaTextBlock:
			fmt.Println("[assistant]:", b.Text)
		case anthropic.BetaToolUseBlock:
			fmt.Printf("[tool call]: %s(%v)\n", b.Name, b.Input)
		}
	}
}
```

### Step-by-Step Iteration

For more control, use `NextMessage()` to advance one turn at a time:

```go
for {
	message, err := runner.NextMessage(ctx)
	if err != nil {
		log.Fatal(err)
	}
	if message == nil {
		break // Conversation complete
	}
	// Process the message...
}
```

### Streaming

Use `BetaToolRunnerStreaming` via `NewToolRunnerStreaming()` for streaming responses:

```go
runner := client.Beta.Messages.NewToolRunnerStreaming(tools, anthropic.BetaToolRunnerParams{
	BetaMessageNewParams: anthropic.BetaMessageNewParams{
		Model:     anthropic.ModelClaudeSonnet5_6,
		MaxTokens: 1024,
		Messages: []anthropic.BetaMessageParam{
			anthropic.NewBetaUserMessage(anthropic.NewBetaTextBlock("What's the weather in Tokyo?")),
		},
	},
})

for eventsIterator := range runner.AllStreaming(ctx) {
	for event, err := range eventsIterator {
		if err != nil {
			log.Fatal(err)
		}
		switch e := event.AsAny().(type) {
		case anthropic.BetaRawContentBlockDeltaEvent:
			switch delta := e.Delta.AsAny().(type) {
			case anthropic.BetaTextDelta:
				fmt.Print(delta.Text)
			}
		}
	}
}
```

Or use `NextStreaming()` for step-by-step streaming:

```go
for !runner.IsCompleted() {
	for event, err := range runner.NextStreaming(ctx) {
		// Handle streaming events...
	}
}
```

## Configuration

### Max Iterations

Limit the number of API calls to prevent runaway loops. When set to 0 (the default), there is no limit and the runner continues until the model's stop reason ends the loop:

```go
runner := client.Beta.Messages.NewToolRunner(tools, anthropic.BetaToolRunnerParams{
	// ...
	MaxIterations: 10, // Stop after 10 API calls (0 = no limit)
})
```

### Modifying Parameters Mid-Conversation

The `Params` field is exported, so you can modify parameters directly:

```go
// Update maximum tokens
runner.Params.MaxTokens = 2048

// Update maximum iterations
runner.Params.MaxIterations = 10

// Add messages to the conversation (direct field access)
runner.Params.Messages = append(runner.Params.Messages, anthropic.NewBetaUserMessage(
	anthropic.NewBetaTextBlock("Now check the weather in London too"),
))

// Or use the convenience method
runner.AppendMessages(anthropic.NewBetaUserMessage(
	anthropic.NewBetaTextBlock("Now check the weather in London too"),
))
```

### Message Threads

The tool runner keeps its conversation in a [message thread](./threads.md) by default. To send the whole history with every request instead, set `DisableThread` when you create the runner:

```go
runner := client.Beta.Messages.NewToolRunner(tools, anthropic.BetaToolRunnerParams{
	BetaMessageNewParams: params,
	DisableThread:        true,
})
```

`System` and `Tools` cannot change during a run unless `DisableThread` is set.

### Compacting the Conversation

With the `compact-2026-09-04` beta you decide when a conversation is compacted: a request with the `Compaction` param returns a single `compaction` block, which then replaces the messages it summarizes. In a tool runner, call `CompactBeforeNextTurn()` and the runner does this for you:

```go
runner := client.Beta.Messages.NewToolRunner(tools, anthropic.BetaToolRunnerParams{
	BetaMessageNewParams: anthropic.BetaMessageNewParams{
		Model:     anthropic.ModelClaudeSonnet5_6,
		MaxTokens: 1024,
		Betas:     []anthropic.AnthropicBeta{anthropic.AnthropicBetaCompact2026_09_04},
		Messages: []anthropic.BetaMessageParam{
			anthropic.NewBetaUserMessage(anthropic.NewBetaTextBlock("Find every page that mentions rate limits.")),
		},
	},
})

for message, err := range runner.All(ctx) {
	if err != nil {
		log.Fatal(err)
	}
	if message.Usage.InputTokens > 100_000 {
		runner.CompactBeforeNextTurn(anthropic.BetaCompactionConfigUnionParam{})
	}
}
```

The call only schedules the compaction. Once the current turn has finished, including any tool calls, the runner requests a summary, replaces its message history with the compaction response the API returns, and carries on. A turn that was paused (`pause_turn`) is resumed and finished first. If the current turn is the last one, the runner compacts and then stops, so the last message of the run is the compaction response. If you call it before the first turn, the compaction is the first request (unless the runner starts by resuming a stopped turn).

The compaction response is returned like any other message and doesn't count towards `MaxIterations`. Its `StopReason` is `compaction`, the summary is in its first content block, and its top-level `Usage.InputTokens` and `Usage.OutputTokens` are 0: what the compaction cost is in `Usage.Iterations`. Calling `CompactBeforeNextTurn()` while handling that message does nothing, so a threshold like the one above doesn't compact twice. With the streaming runner, read the message from `runner.LastMessage()` once the turn's events have been consumed.

`CompactBeforeNextTurn()` takes the same config as the `Compaction` field of `BetaMessageNewParams`, and the zero value means `{"type": "summarize"}`. For example, to give your own summarization instructions:

```go
runner.CompactBeforeNextTurn(anthropic.BetaCompactionConfigUnionParam{
	OfSummarize: &anthropic.BetaSummarizeCompactionParam{
		Instructions: anthropic.String("Keep the page URLs found so far."),
	},
})
```

A few things to know:

- Calling it again before the compaction runs replaces the pending one.
- The runner doesn't add the beta for you, so pass it in `Betas`.
- `ContextManagement`, `StopSequences`, a `ToolChoice` that forces tool use (`any` or `tool`) and the output format (`OutputConfig.Format` or `OutputFormat`, and the `OutputConfig.Format` of each entry in `Fallbacks`) are left out of the compaction request, because the API doesn't accept them together with `Compaction`, and are sent again afterwards. While `ContextManagement` has a compaction edit (`compact_20260112`) the compaction is not sent: the next `NextMessage()` or `NextStreaming()` call returns an error and the pending compaction is dropped.
- With the streaming runner, don't replace or append to `Params.Messages` while the compaction response is streaming, because that response is about to replace them. If you do, the stream ends with an error and your messages are kept. Other params can still be changed.
- If the API returns no summary, the runner prints a warning to stderr and keeps the history as it is.
- If the run ends on a turn that was cut short with tool calls that never ran (`max_tokens`, for example), the pending compaction is skipped with a warning printed to stderr. With the resumption beta, the same goes for a turn whose last complete block is thinking or a server tool's call or result. It is also skipped if the run stops at `MaxIterations` or you stop iterating.
- The `Compaction` param itself can't be set in the runner's `Params`, because every request in the loop would compact again: the next `NextMessage()` or `NextStreaming()` call clears it and returns an error.
- If the compaction request itself fails, the error is returned and the compaction is not retried. Call `CompactBeforeNextTurn()` again if you carry on.

### Changing Tools Mid-Conversation

`runner.Params.Tools` cannot be changed between turns on a message thread, and without a thread a change invalidates the prompt cache for the whole conversation. `AddTools`, `AddToolParams`, `RemoveTools` and `RemoveToolsByNames` change the model's tools and keep the cache: they leave `Params.Tools` as it is and tell the model about the change in a `role: "system"` message. Requests must include the `inline-tools-2026-09-15` beta, which the runner does not add for you.

```go
runner := client.Beta.Messages.NewToolRunner([]anthropic.BetaTool{readFileTool}, anthropic.BetaToolRunnerParams{
	BetaMessageNewParams: anthropic.BetaMessageNewParams{
		// ...
		Betas: []anthropic.AnthropicBeta{anthropic.AnthropicBetaInlineTools2026_09_15},
	},
})

for message, err := range runner.All(ctx) {
	// ...
	if db.JustConnected() {
		runner.AddTools(dbQueryTool)
	}
	if db.JustDisconnected() {
		runner.RemoveTools(dbQueryTool)
		// or, by name: runner.RemoveToolsByNames("db_query")
	}
	if wantsWebSearch(message) {
		runner.AddToolParams(anthropic.BetaToolUnionParam{
			OfWebSearchTool20250305: &anthropic.BetaWebSearchTool20250305Param{MaxUses: anthropic.Int(3)},
		})
	}
}
```

- `AddTools` sends each tool's full definition to the model with the next request. The runner runs the tool straight away, in place of any earlier tool of the same name: a call the model has already made in the message you're handling runs the new one.
- `AddToolParams` sends a definition exactly as given, for server tools such as web search. The runner never runs a client tool added this way: a call to it gets the same "not found" error result as a call to an unknown tool, and a tool the runner ran under that name stops running straight away.
- `RemoveTools` and `RemoveToolsByNames` take effect in the runner immediately. A call to a removed tool, including one in the message you were just handed, gets the "not found" error result; a call that has already started is not interrupted. The tool stays removed until you pass it to `AddTools` again. Removing a server tool only tells the model.
- The changes you make while handling one message are sent together, in the order you made them, as a single system message right after that turn's tool results (or after your first message, if you make them before the first request). After a `pause_turn` message, which the runner sends back unchanged so the API resumes the turn, they are sent one request later, because the API does not take a tool change directly after a paused turn. They also wait if the runner starts by resuming a stopped turn. A compaction requested with `CompactBeforeNextTurn` carries them, except one that follows the final message. Changes you make after the final message are never sent.
- If the conversation starts from a `compaction` block made elsewhere whose `tool_changes` removes a tool you also pass to the runner, the API applies the removal for the model but the runner does not refuse the tool locally; call `RemoveTools` for it.
- In the rare case where a compaction response comes back without `tool_changes` even though the summarized messages added or removed tools, the model goes back to the tools in `Params.Tools` and the runner does not detect it. Call `AddTools` or `RemoveTools` again after that compaction if you need the change restored.

### Inspecting State

```go
// Get most recent assistant message
lastMsg := runner.LastMessage()

// Get full conversation history (returns a copy)
messages := runner.Messages()

// Check iteration count
count := runner.IterationCount()

// Check if completed
if runner.IsCompleted() {
	// ...
}
```

## Error Handling

Tool execution errors are automatically converted to error results and sent back to Claude, allowing it to recover or try a different approach:

```go
func handler(ctx context.Context, input MyInput) (anthropic.BetaToolResultBlockParamContentUnion, error) {
	if input.City == "" {
		return anthropic.BetaToolResultBlockParamContentUnion{}, errors.New("city is required")
	}
	// ...
}
```

The error message will be sent to Claude as a tool result with `is_error: true`.

## Parallel Tool Execution

When Claude requests multiple tool calls in a single message, they are executed in parallel using an `errgroup`. This provides:

- Concurrent execution for better performance
- Proper context cancellation handling
- Results returned in the correct order

## Managed-agents sessions

The same `anthropic.BetaTool` shape works for managed-agents sessions. Two helpers cover the self-hosted side:

- `client.Beta.Sessions.Events.NewToolRunner(ctx, sessionID, anthropic.SessionToolRunnerOptions{...})` runs the matching tool for each call the session is waiting on, posts the result, and yields each dispatched call. Use it directly to observe each call, and `defer runner.Close()`. It sends no heartbeats for the work item; the worker does.
- `environments.NewEnvironmentWorker(client, environments.EnvironmentWorkerOptions{...})` (in `github.com/anthropics/anthropic-sdk-go/v2/lib/environments`) is the full worker: `worker.Run(ctx)` polls the environment for work and, for each session, sets up the workdir and skills, runs your tools, and keeps the work item alive until the session is done. `worker.HandleItem(ctx, environments.HandleItemOptions{...})` does the same for one item you've already claimed.

Empty `HandleItemOptions` fields fall back to `ANTHROPIC_WORK_ID`, `ANTHROPIC_ENVIRONMENT_ID`, `ANTHROPIC_SESSION_ID` and `ANTHROPIC_ENVIRONMENT_KEY`, which `ant beta:worker poll --on-work` sets. If you iterate `environments.WorkPoller` yourself, turn `AutoStop` off and pass the item: `worker.HandleItem(ctx, environments.HandleItemOptions{WorkID: work.ID, EnvironmentID: work.EnvironmentID, SessionID: work.Data.ID, EnvironmentKey: environmentKey, WorkSecret: work.Secret})`. To take over from a process that already sent heartbeats for the item, pass the last `last_heartbeat` it got as `ExpectedLastHeartbeat`.

The standard `agent_toolset_20260401` tools (`bash`, `read`, `write`, `edit`, `glob`, `grep`), the workdir/skills `AgentToolContext`, and the skill-download helper live in `github.com/anthropics/anthropic-sdk-go/v2/tools/agenttoolset`; `agenttoolset.BetaAgentToolset20260401(env)` returns them as a plain `[]anthropic.BetaTool` you can filter or extend. The file tools confine to the workdir (symlink-aware) and are safe without a sandbox; `bash` is unrestricted and should run inside one.

**Calls run one at a time by default.** Pass a higher `MaxConcurrentCalls` (negative for no limit) to run the calls of different session threads concurrently. Your tools must then be safe to call concurrently. An interrupt or the 325 s limit can cancel a call, so honor `ctx` in your tools.

## Examples

See the [examples](./examples) directory for complete working examples:

- [examples/tool-runner](./examples/tool-runner) - Basic tool runner usage
- [examples/tool-runner-streaming](./examples/tool-runner-streaming) - Streaming with tool runner
- [examples/message-threads](./examples/message-threads) - A conversation on a message thread
- [examples/managed-agents-self-hosted-sandbox-worker](./examples/managed-agents-self-hosted-sandbox-worker) - Self-hosted environment worker
